Skip to main content

What Certifications has Anthropic obtained?

Updated yesterday

This article is about our commercial products such as Claude for Work and the Anthropic API. For our consumer products such as Claude Free, Pro, Max and when accounts from those plans use Claude Code, see here.

Anthropic is committed to the safety and security of our users' information and maintains the following compliance credentials:

  • HIPAA-ready configuration (BAA available)

  • ISO 27001:2022 (Information Security Management)

  • ISO/IEC 42001:2023 (AI Management Systems)

  • SOC 2 Type I & Type II

For more information and to request copies of our compliance documentation, please visit our Trust Portal.

Did this answer your question?