Skip to main content

What is your approach to GDPR or related issues?

We approach data privacy and security holistically, assessing worldwide privacy laws and regulations together with our customers’ needs in the unique context of artificial intelligence and large language models. Our Privacy Policy, Data Processing Addendum, and Help Center articles explain how Anthropic handles personal data, whether directly from consumers or when we act as a processor for our customers.

Did this answer your question?