Skip to main content

What Cookies Does Anthropic Use?

The following tables provide brief descriptions of the cookies used on Anthropic websites.

These tables may be updated from time to time. Please take a look at our Cookie Policy if you'd like more information on how and why we use cookies.

Necessary Cookies

Necessary cookies are used to provide basic functionality of our Services and cannot be refused - for example: authentication, site preferences (including cookie opt-out preference), or security.

Cookie Name

Purpose

Domain

First or Third Party

Lifespan

sessionKey

Authentication

.anthropic.com, .claude.ai, console.anthropic.com

First

1 month

sessionKeyV2

Authentication

.anthropic.com, .claude.ai, console.anthropic.com

First

1 hour

activitySessionId

Authentication

.anthropic.com, claude.ai, .console.anthropic.com

First

12 hours

CH-prefers-color-scheme

Preferences

.anthropic.com, claude.ai, .console.anthropic.com

First

1 year

lastActiveOrg

Preferences

.anthropic.com, claude.ai,

First

1 year

__ssid

Security

.anthropic.com, .claude.ai

First

13 months

anthropic-device-id

Security

claude.ai,

.console.anthropic.com

First

10 months

anthropic-consent-preferences

Security

.anthropic.com, .claude.ai, claude.dev

First

1 year

console-sidebar-expanded

Preferences

.anthropic.com, .claude.ai

First

1 year

user-sidebar-visible-on-load

Preferences

.claude.ai

First

1 year

cai_touch

Security

.claude.ai

First

1 year

__stripe_mid

Security

.anthropic.com, .claude.ai

Stripe

1 year

__cf_bm

Security

.anthropic.com, claude.ai, .console.anthropic.com

Cloudflare

30 minutes

cf_clearance

Security

.anthropic.com, claude.ai, .console.anthropic.com

Cloudflare

1 year

Google security cookies (various)

Functionality and Security

.google.com

Google

various

intercom-device-id-#######

Functionality and Security

.anthropic.com, .claude.ai

Intercom

9 months

intercom-id-#######

Support Preferences

.anthropic.com, .claude.ai

Intercom

1 week

intercom-session-#######

Support Preferences

.anthropic.com, .claude.ai

Intercom

1 week

__Secure-ROLLOUT_TOKEN

Functionality

.anthropic.com, .claude.com

YouTube

6 months

__Secure-YEC

Security

.anthropic.com, .claude.com

YouTube

13 months

__Secure-YENID

Security

.anthropic.com, .claude.com

YouTube

13 months

__Secure-YNID

Support Preferences

.anthropic.com, .claude.com

YouTube

6 months

VISITOR_INFO1_LIVE

Security Advertising

.anthropic.com, .claude.com

YouTube

6 months

VISITOR_PRIVACY_METADATA

Functionality

.anthropic.com, .claude.com

YouTube

6 months

YSC

Security

.anthropic.com, .claude.com

YouTube

Session

Analytics Cookies

Analytics cookies are not necessary to deliver our Services, but they do enhance performance of our Services - for example: analyzing website traffic or performance, or understanding how you interact with our website or Services. You can control how and when your personal data is shared or used by clicking here or enabling global privacy controls.

Cookie Name

Purpose

Domain

First or Third Party

Lifespan

ajs_anonymous_id, ajs_user_id

Performance and Analytics

.anthropic.com, claude.ai

First

1 year

Google Analytics cookies (various)

Performance and Analytics

various (more info)

Google

various

li_giant

Conversion tracking analytics

.anthropic.com, claude.ai

LinkedIn

7 days

oribi_cookie_test

Conversion tracking analytics

.anthropic.com, claude.ai

LinkedIn

Session

oribili_user_guid

Analytics

.anthropic.com, claude.ai

LinkedIn

1 year

ln_or

Analytics

.anthropic.com, claude.ai

LinkedIn

1 day

Marketing Cookies

Marketing cookies are not necessary to deliver our Services, but they do help us market our Services more effectively to users that we, our service providers, and our business partners believe may be interested in using our Services. They also help provide us with aggregated reporting and help us know when marketing content has been shown to you. You can control how and when your personal data is shared or used by clicking here or enabling global privacy controls.

Cookie Name

Purpose

Domain

First or Third Party

Lifespan

Google Advertising cookies (various)

Targeted Marketing

various

Google

various

_fbc

Targeted Marketing

.anthropic.com, claude.ai

Facebook

2 years

_fbp

Targeted Marketing

.anthropic.com, claude.ai

Facebook

90 days

_rdt_uuid

Targeted Marketing

.anthropic.com, claude.ai

Reddit

1 year

_rdt_cid

Targeted Marketing

.anthropic.com, claude.ai

Reddit

1 year

_ttclid

Targeted Marketing

.anthropic.com, claude.ai

TikTok

90 days

guest_id

Targeted Marketing

.twitter.com

Twitter

348 days

guest_id_ads

Targeted Marketing

.twitter.com

Twitter

348 days

guest_id_marketing

Targeted Marketing

.twitter.com

Twitter

348 days

personalization_id

Targeted Marketing

.twitter.com

Twitter

348 days

muc

Targeted Marketing

.t.co

Twitter

400 days

muc_ads

Targeted Marketing

.t.co

Twitter

400 days

_uetsid

Targeted Marketing

claude.ai, claude.com

Microsoft

1 day

_uetvid

Targeted Marketing

claude.ai, claude.com

Microsoft

390 days

_uetmsclkid

Targeted Marketing

claude.ai, claude.com

Microsoft

90 days

MUID

Targeted Marketing

bing.com

Microsoft

390 days

Cookie Settings

You can control how and when your personal data is shared or used in the following ways:

  1. Clicking on "Terms and policies > Privacy choices" in the footer of our main website (anthropic.com)

  2. Clicking on "Settings > Help > Your privacy choices" in the overflow menu of claude.ai:

  3. Enabling global privacy controls in your browser


    ​

Did this answer your question?