# How long do you store my data?

*This article is about our consumer products such as Claude Free, Pro, Max and when accounts from those plans use Claude Code. For our commercial products such as Claude for Work and the Anthropic API, see* *[here](https://privacy.anthropic.com/en/articles/7996866-how-long-do-you-store-personal-data).*

Anthropic retains your personal data for as long as reasonably necessary for the purposes and criteria outlined in our [Privacy Policy](https://www.anthropic.com/legal/privacy).

## Standard Retention Timeframe

## Controlling Your Chats

You control your chats with Claude and can [delete your conversations](https://privacy.anthropic.com/en/articles/8230524-how-can-i-delete-or-rename-a-conversation) at any time. When you delete a conversation it’s:

- Removed from your chat history immediately

- Deleted from our back-end storage systems within 30 days

## If You Allow Us to Use Your Data to Improve Claude

If you allow us to use your chats or coding sessions to improve Claude, we may retain your data in a de-identified format for up to 5 years in our model training pipelines. This retention period only applies to new or resumed chats after the model training setting has been enabled. You can learn more about how our models are trained [here](https://privacy.anthropic.com/en/articles/10023555-how-do-you-use-personal-data-in-model-training).

You can change your privacy settings with respect to model training at any time following these steps [here](https://privacy.anthropic.com/en/articles/12109829-how-do-i-change-my-model-improvement-privacy-settings).

If you decide to turn off the model improvement setting, we will not use your previous or new chats or coding sessions for future model training. Additionally, if you delete a chat from your chat history, it will not be used to train future models. Your data will still be included in model training runs that are already in progress, or in models that have been trained.

Your Incognito chats are not used to improve Claude, even if you have enabled Model Improvement in your [Privacy Settings](https://claude.ai/settings/data-privacy-controls). [Learn more](https://support.anthropic.com/en/articles/12260368-using-incognito-chats) about Incognito chats.

​

## Usage Policy Violations

We retain inputs and outputs for up to 2 years and trust and safety classification scores for up to 7 years if your chat or session is flagged by our automated trust and safety systems as violating our [Usage Policy](https://www.anthropic.com/legal/aup).

In all cases, we may retain chats and coding sessions as required by law, to resolve disputes, or as necessary to combat violations of our Usage Policy.

​

## Feedback Data

Where you have provided feedback to us (e.g. by submitting feedback through our thumbs up/down button or sent bug reports), we retain data associated with that submission for 5 years. [Learn more](https://privacy.anthropic.com/en/articles/10023580-is-my-data-used-for-model-training).

## Additional Information

We may anonymize or de-identify your personal data for research or statistical purposes, in which case we may retain this information for longer.

In all cases, we may retain chats and coding sessions as required by law, to resolve disputes, or as necessary to combat violations of our Usage Policy.

For more information about our privacy practices, please see our [Trust Center](https://trust.anthropic.com/) and [Privacy Policy](https://www.anthropic.com/legal/privacy).