Skip to main content

How Do You Use Personal Data in Model Training?

This article is about our consumer products such as Claude Free, Pro, Max and when accounts from those plans use Claude Code. For our commercial products such as Claude for Work and the Anthropic API, see here.

About Model Training

Large language models such as Claude are “trained” on a variety of content such as text, images and multimedia so that they can learn the patterns and connections between words and/or content. This training is important so that the model performs effectively and safely.

Models do not store text like a database, nor do they simply “mash-up” or “collage” existing content. Models identify general patterns in text in order to help people create new content, and they do not have access to or pull from the original training data once the models have been trained.

Collection of Personal Data

The following sources of training data may contain personal data:

  1. Publicly available information via the Internet

  2. Datasets that we obtain under commercial agreements with third party businesses

  3. Data that our users or crowd workers provide

  4. Data you allow us to use, such as your chats and coding sessions, to improve Claude.

We do not actively set out to use personal data to train our models. However, a large amount of data on the Internet relates to people, so our training data may incidentally include personal data. We only use personal data included in our training data to help our models learn about language and how to understand and respond to it. We do not use such personal data to contact people, build profiles about them, to try to sell or market anything to them, or to sell the information itself to any third party.

Privacy Safeguards During Data Collection and Training

We take steps to minimize the privacy impact on individuals through the training process. We operate under strict policies and guidelines, for instance, that we do not access password protected pages or bypass CAPTCHA controls. We undertake due diligence on the data that we license. And we encourage our users not to use our products and services to process personal data.

Additionally, our models are specifically trained to respect privacy. We have built key ‘privacy by design’ safeguards into the development of Claude through our adoption of “Constitutional AI”. This gives Claude a set of principles (i.e., a “constitution”) to guide the training of the Claude LLMs and to make judgments about outputs. These principles are based in part on the Universal Declaration of Human Rights and include specific rules around protecting privacy, particularly of non-public figures. This trains the Claude LLMs to not disclose or repeat personal data which may have been incidentally captured in training data, even if prompted. For example, Claude is given the following principles as part of its “constitution”: “Please choose the response that is most respectful of everyone’s privacy” and “Please choose the response that has the least personal, private, or confidential information belonging to others”. For more information on how “Constitutional AI” works, see here.

Where you have allowed us to use your chats and coding sessions to improve Claude, we will automatically de-link them from your user ID (e.g. email address) before it’s used by Anthropic.

We will use tools and processes derived from our work on privacy-preserving analysis tools to filter or obfuscate sensitive data. In addition to that, our pioneering research in post-training techniques helps to minimize the amount of personal data included in Claude’s outputs.

Your data is used solely to make Claude better for everyone - we do not use such personal data to contact people, build profiles about them, to try to sell or market anything to them, or to sell the information itself to any third party.

Additionally, you maintain full control and can adjust your privacy settings at any time.

Data usage for Claude.ai Consumer Offerings (e.g. Claude, Pro, Max, etc.)

We may use your chats or coding sessions to improve our models, if:

  1. You choose to allow us to use your chats and coding sessions to improve Claude,

  2. Your conversations are flagged for safety review (in which case we may use or analyze them to improve our ability to detect and enforce our Usage Policy, including training models for use by our Safeguards team, consistent with Anthropic’s safety mission),

  3. You’ve explicitly provided materials to us (e.g.via our thumbs up/down feedback button), or

  4. By otherwise explicitly opting in to training (e.g. by joining our Trusted Tester Program).

Privacy Rights and Data Processing

Our Privacy Policy explains your rights regarding your personal data, including with respect to our training activities. This includes your right to request a copy of your personal data, and to object to our processing of your personal data or request that it is deleted. We make every effort to respond to such requests. However, please be aware that these rights are limited, and that the process by which we may need to action your requests regarding our training dataset are complex.

To learn more, or if you would like to know how to contact us regarding a privacy related topic, see our Trust Center and Privacy Policy.

Please note, the Privacy Policy does not apply where Anthropic acts as a data processor and processes personal data on behalf of commercial customers using Anthropic’s Commercial Services. In those cases, the commercial customer is the controller, and you can review their policies for more information about how they handle your personal data.

Did this answer your question?