Skip to main content

Is my data used for model training?

This article is about our consumer products such as Claude Free, Pro, Max and when accounts from those plans use Claude Code. For our commercial products such as Claude for Work and the Anthropic API, see here.

We will use your chats and coding sessions (including to improve our models) if:

  1. You choose to allow us to use your chats and coding sessions to improve Claude, learn more here

  2. Your conversations are flagged for safety review (in which case we may use or analyze them to improve our ability to detect and enforce our Usage Policy, including training models for use by our Safeguards team, consistent with Anthropic’s safety mission)

  3. By otherwise explicitly opting in to training (e.g. joining our Trusted Tester Program)

Chat and coding session data we may use for improving our models includes the entire related conversation, along with any content, custom styles or conversation preferences, as well as data collected when using Claude for Chrome. It does not include raw content from connectors (e.g. Google Drive), including remote and local MCP servers, though data may be included if it’s directly copied into your conversation with Claude.

Incognito chats

Your Incognito chats are not used to improve Claude, even if you have enabled Model Improvement in your Privacy Settings. Learn more about incognito chats.

Feedback

When you provide us feedback via our thumbs up/down button, we will store the entire related conversation, including any content, custom styles or conversation preferences, in our secured back-end for up to 5 years. Feedback data does not include raw content from connectors (e.g. Google Drive), including remote and local MCP servers, though data may be included if it’s directly copied into your conversation with Claude.

We de-link your feedback from your user ID (e.g. email address) before it’s used by Anthropic. We may use your feedback to analyze the effectiveness of our Services, conduct research, study user behavior, and train our AI models as permitted under applicable laws. We do not combine your feedback with your other conversations with Claude.

Here’s an example of what you’ll see when using the thumbs up / down button to provide a feedback report:

Did this answer your question?