We approach data privacy and security holistically, assessing worldwide privacy laws and regulations together with our customers’ needs in the unique context of artificial intelligence and large language models. Our Privacy Policy, Data Processing Addendum, and Help Center articles explain how Anthropic handles personal data, whether directly from consumers or when we act as a processor for our customers.
