Skip to main content

Why am I receiving an 'Output blocked by content filtering policy' error?

Updated over a month ago

Some Claude users may encounter refusals or errors with the message ‘Output blocked by content filtering policy’. These refusals do not reflect Anthropic’s judgments about the propriety of any content. Instead, they generally arise from Anthropic’s efforts to prevent Claude from being used to replicate or regurgitate pre-existing materials. Anthropic takes these steps because Claude’s purpose is to generate new content and ideas, not to reproduce content that already exists. We also prohibit in our terms and policies use of our services in ways that infringe, misappropriate, or violate intellectual property or other legal rights.

We’re mindful that some users may encounter these refusals or errors when they aren’t intending for Claude to replicate or regurgitate anything. We know this can be frustrating, and welcome your feedback and insights as we iterate on our tooling to improve our users’ experiences with our services.

Conversely, if you are receiving these messages because you are trying to elicit copyrighted content, we may warn you or, in cases of repeat violations, suspend or terminate your account.

Did this answer your question?