Skip to main content

What is Anthropic’s policy for handling governmental requests for user information?

Updated over a month ago

Trust and transparency are paramount values. Accordingly:

  1. Anthropic does not disclose information about customers or end users of our services in response to government requests except in accordance with valid legal process (eg., a validly issued subpoena or warrant). We will make an exception to this policy if we believe there is an emergency that may result in imminent physical harm or death, and providing such information without delay may avert that emergency.

  2. We evaluate each request to ensure that it’s legally valid, and we may reject requests that are overly broad or vague.

  3. We will also provide users notice if their data is requested, unless we believe we're legally prohibited from doing so, or other rare exceptions apply, including where a child is at risk of harm or in cases of emergency. In particular, if data is sought on an API or enterprise customer, we will generally ask the requester to contact our customer in the first instance.

Did this answer your question?