Skip to main content

Deleting Claude accounts

This article is about our consumer products such as Claude Free, Pro, Max and when accounts from those plans use Claude Code. For our commercial products such as Claude for Work and the Anthropic API, see here.

Please note, if you are a Claude Pro user, you will need to cancel your Claude Pro subscription and wait until the end of your current subscription period to delete your account.

Once you are logged in, click your initials or name in the lower left corner and select "Settings." From the Settings page, select "Account":

Considerations for paid Claude accounts

Before deleting Claude accounts with paid subscriptions (Pro or Max plans):

  1. Cancel your subscription from your Billing settings.

  2. Wait until the end of your current subscription period.

  3. Once the subscription lapses, proceed with account deletion.
    ​

Click "Delete Account" and follow the prompts. Please note that deleting your account is permanent and you will no longer have access to saved chats. If you wish to keep your data, we recommend exporting it before deletion by following the steps listed here.

If you have multiple accounts associated with the same email address, you'll need to specify which accounts you want to delete when making your request.

There are some scenarios where you will need to contact our team to delete your account. If this is the case, it will be noted in your account:

Third-Party Services

If you are accessing Claude through a third party service (e.g., Quora’s Poe or Slack), you will need to request account deletion through that third party service provider.

To learn more about our retention periods for Consumer accounts see here.

Did this answer your question?