Skip to main content

How can I delete or rename a conversation?

This article is about our consumer products such as Claude Free, Pro, Max and when accounts from those plans use Claude Code. For our commercial products such as Claude for Work and the Anthropic API, see here.

Deleting and Renaming Individual Conversations

To delete or rename an individual conversation:

  1. Navigate to the conversation you want to delete or rename.

  2. Click on the name of the conversation at the top of the screen.

  3. Select either "Delete" or "Rename" from the options that appear:

Deleting Conversations in Bulk

To delete multiple conversations at once:

  1. Navigate to your Recents by hovering over the left side of your window and selecting "View all".

  2. Hover over the conversations you want to delete, and check the selection box that appears.

  3. Once you've selected the conversations to delete, click on the "Delete Selected" button.

Did this answer your question?