Skip to main content

What personal data will be processed by Computer use?

This article is about our commercial products such as Claude for Work and the Anthropic API. For our consumer products such as Claude Free, Pro, Max and when accounts from those plans use Claude Code, see here.

What is Computer Use?

Computer use is a beta feature included in our new models.

With computer use, developers can direct Claude to use computers the way people do—by interpreting screen content, moving a cursor, clicking, and inputting text.

Computer use is currently only available to our commercial customers using the Anthropic API, and must be built and enabled by a developer.

What Personal Data May Be Processed by Computer Use?

When prompted by a user, computer use will process and collect screenshots from the computer's display that Claude uses to interpret and interact with the interface, along with the user’s Inputs and Outputs. Anthropic will not collect any additional data from users' computer interface.

When using our commercial products (e.g. Claude for Work, Anthropic API, etc.), Anthropic does not use your Inputs or Outputs to train our models, unless you explicitly report materials to us, or have otherwise opted in to training (e.g. Development Partner Program). Read more here.

By default, Anthropic will automatically delete all screenshots from our backend within 30 days, unless the customer and Anthropic have agreed to different terms. Anthropic retains this data to help enforce our Usage Policy. Learn more.

For more information about our computer use, please see our Announcement and Docs.

Did this answer your question?