Skip to main content

What personal data is collected when using dictation on the Claude mobile apps?

This article is about our consumer products such as Claude Free, Pro, Max and when accounts from those plans use Claude Code. For our commercial products such as Claude for Work and the Anthropic API, see here.

Dictation allows you to speak your prompt to Claude. Your spoken words are then converted to text, which is used to prompt Claude as if you had typed them out. Learn more about using dictation here.

After converting your speech input to text, we delete your audio recording but the text of your chat will be retained in accordance with our retention periods.

We do not use your voice for training our models. If you have allowed us to use your chats or coding sessions to improve Claude, the transcribed text may be used in accordance with your privacy settings. Learn more.

Learn more about our privacy practices by visiting our Privacy Policy and Privacy Center.

Did this answer your question?