Skip to main content

What Personal data is collected when using dictation on the Claude Mobile Apps?

This article is about our commercial products (e.g. Claude for Work, Anthropic API, etc.). For our consumer products (e.g. Claude Free, Pro, Max (and when using Claude Code with those accounts)), see here.

Dictation allows you to speak your prompt to Claude. Your spoken words are then converted to text, which is used to prompt Claude as if you had typed them out. Learn more about using dictation here.

After converting your speech input to text, we delete your audio recording, but the text of your chat will be retained in accordance with our retention periods.

We do not use your voice for training our models.

Learn more about our privacy practices by visiting our Privacy Policy and Privacy Center.

Did this answer your question?