Skip to main content

Updates to our Privacy Policy

At Anthropic, we regularly review and update our Privacy Policy to better protect and inform you. As our products evolve we will keep you informed of the changes here.

Summary of changes to our Privacy Policy, effective January 12, 2026

We’ve made two minor updates:

  1. Added a link to our new Consumer Health Data Privacy Policy, which applies to users in US states with consumer health data laws who choose to integrate third-party health applications with Claude.

  2. Consolidated our regional supplemental disclosures under Section 11 of our Privacy Policy.

Summary of changes to our Privacy Policy, effective October 8th, 2025

We’ve made two minor updates: updating the effective date of the previous changes to the Privacy Policy from September 28 to October 8, and clarifying language in section 10 related to how we communicate with users and promote our Services.

Summary of changes to our Privacy Policy, effective September 28th, 2025

Model Training

For users of our consumer products (Claude Free, Pro, and Max, and when using Claude Code with these accounts) we may use your chats and coding sessions to improve Claude, if you choose to allow us to. Learn more here.

We’ve updated and renamed our “Notice on Model Training” to our “Non-User Privacy Policy”.

Updated Data Retention Period

If you choose to allow us to use your data to improve Claude, we’ll retain this data for 5 years. This retention period also applies to feedback shared with us (for example through our thumbs up/down button). Learn more here.

Technical Information

We’ve added “Technical Information” to Section 10 (Legal Bases for Processing) of our Privacy Policy which includes your device location. When you choose to share your location with Claude, we will use that information to help you pull relevant information for your query (such as restaurant recommendations for a particular city). Learn more here.

Summary of changes to our Privacy Policy, effective May 1, 2025

We’ve added a reference to the Development Partner Program in Section 10 (Legal Bases of Processing).

Summary of changes to our Privacy Policy, effective February 19, 2025

We’ve made minor updates to clarify how our users can use our services (including optional features like integrating with other applications and sharing content with others).

Summary of changes to our Privacy Policy, effective December 17, 2024

You will see that we have:

  • Updated our wording to give more relevant examples of the instances in which Anthropic acts as a data processor when processing personal data on behalf of our commercial users;

  • Included a link to our new Notice on Model Training (more details below)

  • Updated our wording to better reflect the variety of interaction methods available with Claude (such as dictation)

  • Clarified potential areas of ambiguity in the previous wording of Section 10 (Legal Bases for Processing). These changes are non-substantive clarifications to better describe our current practices and do not stem from any changes to our data processing activities

  • Reorganized some of the sections to make content easier to read (again without changing the substance of any of our disclosures)

  • Expanded Section 12 (Supplemental Disclosures for Residents of Brazil) to reflect our use of Standard Contractual Clauses (SCCs) for international data transfers outside of Brazil

We have published a new Notice on Model Training to explain how our large language models are ‘trained’ and how personal data obtained from third party sources may be used as part of the training process. This notice also includes information about the ways in which personal data of individuals who are not registered users of our services may incidentally be processed as part of our services, and the privacy rights such individuals may have with respect to their personal data.

Previous Versions

You can view the previous version of our Privacy Policy using the Previous Version link at the top of the policy page. For reference, we’ve linked to all previous versions of our privacy policy below:

Did this answer your question?