Skip to main content

Configure custom data retention controls for Enterprise plans

Updated this week

This feature is available to Enterprise plan customers. To set custom retention periods for your organization, you must have either a Primary Owner or Owner role.

This article is about our commercial products such as Claude for Work and the Anthropic API. For our consumer products such as Claude Free, Pro, Max and when accounts from those plans use Claude Code, see here.

Custom data retention controls allow organizations to manage how long Claude stores conversation and project data. This article explains how to set up and manage data retention periods for your organization.

How data retention works

Data retention is based on the last observed activity:

  • For chats: Retention period starts from the time of the last message in the conversation.

  • For projects: Retention period starts from the time the project was last updated (this includes chat creation or project knowledge base modifications).

    • Note that your custom data retention periods set for projects will supersede your custom retention periods for any chats.

The minimum retention period is 30 days, and each month is counted as 30 days. For example, a three-month retention period equals 90 days.

What gets deleted

When data reaches the end of its retention period:

  • For chats: All chats (including chats within projects) and any artifacts within those chats will be deleted.

  • For projects: All projects will be deleted, including any chats and artifacts within those projects.

Important considerations

  • Deletion occurs at midnight UTC on the scheduled day.

  • By default, data is retained indefinitely unless a custom retention period is set.

  • When you modify retention settings, any data that falls outside the new retention period will be deleted immediately upon saving.

  • Data past its retention period will be permanently deleted and cannot be recovered.

Setting up data retention

To set custom retention periods:

  1. Log in to your Owner Enterprise plan account.

  2. Set your desired retention period (minimum 30 days).

  3. Save your changes.

Example retention calculation

If a conversation’s last message is at 3PM UTC on March 1 with a 30-day retention period, the deletion will occur at midnight UTC on March 31.

Monitoring retention-related activities

All retention-related actions and changes are automatically tracked in audit logs. You can access these logs to monitor changes to retention settings and data deletion events.

Did this answer your question?