Skip to main content

How does Anthropic protect the personal data of Claude users?

Updated over a month ago

This article is about our consumer products such as Claude Free, Pro, Max and when accounts from those plans use Claude Code. For our commercial products such as Claude for Work and the Anthropic API, see here.

At Anthropic, we're committed to protecting your privacy and securing your data. Here's how we keep your information safe:

Your Data Protection

  • Encryption: Your data is automatically encrypted both while in transit, and stored (at rest).

  • Limited Access: By default, Anthropic employees cannot access your conversations unless:

    • You explicitly consent to share your data with us as a part of giving us feedback (learn more).

    • Review is needed to enforce our Usage Policy. In such cases, your conversation data is protected through strict access controls– only designated members of our Trust & Safety team may access this data on a need-to-know basis as a part of their evaluation process.

Our Security Measures

We use a variety of industry-standard security measures to protect your data, including but not limited to:

System Security

  • Regular security monitoring and vulnerability checks.

  • Up-to-date anti-malware protection.

  • Secure remote access requiring multi-factor authentication.

  • Strict password policies and unique login credentials.

  • Mobile device management policies.

  • Network segmentation.

Organizational Security

  • Annual security and privacy training for all employees.

  • Regular security assessments.

  • Comprehensive system inventory management.

  • Secure company device management policies.

  • Employee access to systems is based on the least privilege principle.

International Data Transfers

As a global company, we may process data in different countries where we or our partners operate. When transferring data outside the EEA or UK, we ensure protection through:

  • Adequacy Decisions: Transfers to countries recognized by the European Commission as having adequate data protection standards.

  • Standard Contractual Clauses (SCCs): Legal agreements which include SCCs with our partners to ensure that the appropriate data protection standards are in place.

Did this answer your question?