Skip to main content

Share and unshare chats

Learn how to create shareable links to your chats with Claude. While chats are always private by default, you can easily create snapshots of your conversations to share via direct link. This guide walks you through the process of sharing and unsharing chats.

Share chats

To share a chat:

  1. Click "Share" in the upper right corner of your chat. If you don't see it, click the three-dot menu "···" next to the chat's title and select "Share session" or "Share chat."

  2. Click the "Copy link" button in the pop out to copy a shareable link.

If you share a chat with a public link, anyone with the link can view the chat snapshot. To invite only certain people by email, see Share a chat with specific people. The chat snapshot includes all messages that were sent before you shared the chat, including any artifacts. Messages you send afterward stay private unless you open the share dialog and click "Update shared chat."

Note: Users on Team and Enterprise plans can't share chats publicly. By default, they can share only with other members of the same organization. An admin can also allow them to invite specific people outside it. Learn more in Share a chat with specific people and Project visibility and sharing.

Share chats with files or MCP integrations

When sharing chats that include uploaded files or MCP (Model Context Protocol) integrations, it's important to understand what information is included in the shared snapshot.

Attached files: If you share a chat that contains an attached file, the file itself isn't included in the shared snapshot and remains private, with one exception: on Team and Enterprise plans, members of your organization may be able to open the chat's files and continue the chat on their own. If they continue it, they keep a copy of its files.

MCP tool calls: When sharing chats that use MCP integrations, the raw data retrieved from MCP tool calls remains hidden in the shared snapshot. The underlying tool call data stays private.

This keeps raw tool data out of the snapshot.

If Claude used your linked accounts in Personal Finance, the snapshot shows your messages and Claude’s responses, including any figures from your accounts. It can also show a chart or artifact that Claude made, figures included. Learn more in Use Personal Finance in Claude.

Unshare chats

To unshare a chat:

  1. Click "Share" in the upper right corner of your chat. If you don't see it, click the three-dot menu "···" next to the chat's title and select "Share session" or "Share chat."

  2. Click the visibility dropdown.

  3. Change the chat from "Public" to "Private" to disable the direct link.

Manage shared chats

You can review a log of shared chats by navigating to Settings > Privacy. Find the Your data section and click “Manage” next to Shared chats.

This will open a Shared chats modal listing the title, date shared, and link to each chat, allowing you to easily review and access all your previously-shared content. From here, you also have the option to click "Unshare" next to each listed chat to revoke access to the last snapshot you shared.

If you don’t have any shared chat snapshots, the Shared chats modal will show "No shared content found."

Did this answer your question?