Skip to main content

How does Clio analyze usage patterns while protecting user data?

Updated over a month ago

Anthropic performs aggregated, privacy-preserving analysis of data to gain insights into the real-world impacts of AI systems and the usage patterns of our products while rigorously maintaining user privacy and the confidentiality of sensitive information. One example of our approach is Clio, a system that enables us to understand important trends and behaviors without compromising individual privacy or customer confidentiality.

When we use Clio for research purposes or to analyze how our products are being used in aggregate, the system:

  • Automatically anonymizes and aggregates information, extracting only general patterns and trends while omitting private or sensitive details

  • Applies multiple privacy safeguards, including minimum aggregation thresholds and automated verification to ensure results do not reveal information about individuals or small groups of customers

  • Provides no access for Anthropic employees to raw user conversations or customer-specific data

  • Focuses all insights on broad, aggregate patterns only, never analyzing any specific individual or customer’s behavior

We have conducted extensive testing, auditing, and benchmarking to validate that Clio's outputs contain no identifiable private information when used for these purposes. For detailed information on Clio's architecture and our rigorous privacy evaluations, please see our research paper.

To further advance our mission, we may also share aggregate, privacy-preserving insights on how our AI systems are being used with external audiences or with the public. Clio implements careful aggregation thresholds that require each insight to represent a meaningful diversity of users and inputs, which guards against identification of an individual’s specific usage patterns.

As described in our research paper, we also use a different version of Clio to improve our safety systems. The results from safety-focused Clio runs can be linked back to individual accounts. We put in place strict access controls to limit who can view these results to a small number of authorized staff.

Did this answer your question?