Skip to main content

How does Clio analyze usage patterns while protecting user data?

Anthropic performs aggregated, privacy-preserving analysis of data to gain insights into the real-world impacts of AI systems and the usage patterns of our products while rigorously maintaining user privacy and the confidentiality of sensitive information. One example of our approach is Clio, a system that enables us to understand important trends and behaviors without compromising individual privacy or customer confidentiality.

When we use Clio for research purposes or to analyze how our products are being used in aggregate, the system:

  • Automatically anonymizes and aggregates information, extracting only general patterns and trends while omitting private or sensitive details

  • Applies multiple privacy safeguards, including minimum aggregation thresholds and automated verification to ensure results do not reveal information about individuals or small groups of customers

  • Provides no access for Anthropic employees to raw user conversations or customer-specific data

  • Focuses all insights on broad, aggregate patterns only, never analyzing any specific individual or customer’s behavior

We have conducted extensive testing, auditing, and benchmarking to validate that Clio's outputs contain no identifiable private information when used for these purposes. For detailed information on Clio's architecture and our rigorous privacy evaluations, please see our research paper.

To further advance our mission, we may also share aggregate, privacy-preserving insights on how our AI systems are being used with external audiences or with the public. Clio implements careful aggregation thresholds that require each insight to represent a meaningful diversity of users and inputs, which guards against identification of an individual’s specific usage patterns.

As described in our research paper, we also use a different version of Clio to improve our safety systems. The results from safety-focused Clio runs can be linked back to individual accounts. We put in place strict access controls to limit who can view these results to a small number of authorized staff.

Did this answer your question?