Skip to main content

How can I delete or rename a conversation?

Deleting and Renaming Individual Conversations

To delete or rename an individual conversation:

  1. Navigate to the conversation you want to delete or rename.

  2. Click on the name of the conversation at the top of the screen.

  3. Select either "Delete" or "Rename" from the options that appear:

Screenshot+2023-08-08+at+2.36.05+PM.png (552×232)

Deleting Conversations in Bulk

To delete multiple conversations at once:

  1. Navigate to your Recents by hovering over the left side of your window and selecting "View all".

  2. Hover over the conversations you want to delete, and check the selection box that appears.

  3. Once you've selected the conversations to delete, click on the "Delete Selected" button.

Did this answer your question?