Skip to main content

Does Claude use my team members’ location?

This article is about our commercial products such as Claude for Work and the Anthropic API. For our consumer products such as Claude Free, Pro, Max and when accounts from those plans use Claude Code, see here.

Optional Collection for Product Features

When your team/organization members use product features that benefit from location data (for example, using web search to ask Claude to find local results), Claude may use their IP address to determine coarse-grained location (city/region level). Anthropic currently does not collect precise location data (e.g. location inferred from GPS, Wifi, Bluetooth, etc.) from our users.

As an administrator, you can disable usage of location data to enhance product features like web search in your settings (Enterprise Plan settings, Team Plan settings)

Team members can also disable usage of their individual location data to enhance their use of product features like web search in their settings.

Mandatory Collection for Security / Anti-Abuse

Anthropic uses IP address and other signals to infer coarse-grained location (country/region level) in order to ensure usage of Claude complies with our terms, prevent abuse, and show users features available in their region. This use is necessary to protect our users and business and cannot be toggled off. Please refer to our Privacy Policy to learn more.

Did this answer your question?