Skip to main content

Does Claude use my location?

This article is about our consumer products such as Claude Free, Pro, Max and when accounts from those plans use Claude Code. For our commercial products such as Claude for Work and the Anthropic API, see here.

Optional Collection for Product Features

When you use product features that benefit from location data (for example, using web search to ask Claude to find local results), Claude may use your IP address to determine coarse-grained location (city/region level).

You can disable usage of location data to enhance product features like web search from your privacy dashboard. Claude's access to location data for non-web surfaces (e.g. the mobile app and browser extension) are managed at the device level.

Mandatory Collection for Platform Security and Anti-Abuse

Anthropic uses IP address and other signals to infer coarse-grained location (country/region level) in order to ensure usage of Claude complies with our terms, prevent abuse, and show users features available in their region. This use is necessary to protect our users and business and cannot be toggled off. Please refer to our Privacy Policy to learn more.

Did this answer your question?