Skip to main content

Who owns and manages the data of my Claude for Education account?

Updated yesterday

This article provides important information about your Claude for Education account associated with your university’s Claude for Education partnership. It includes details about data access and control that were shared with you when your Claude for Education account was set up.

This article is about Claude for Education (a commercial product). For more information about our other commercial products such as Claude for Work and the Anthropic API see here. For our consumer products such as Claude Free, Pro, Max and when accounts from those plans use Claude Code, see here.

Default Settings and Account Management

Your university’s organization's designated Primary Owner manages your Claude for Education account and all associated data.

On Claude for Education, by default, the following capabilities are disabled by default:

  • Primary Owner Data Exports

  • Audit Log

  • Thumbs Feedback

These settings reflect Anthropic’s default approach to Claude for Education, but we understand that universities may have legitimate needs to access data. In these situations, the Primary Owner will need to reach out to Anthropic support to request and enable access.

This includes the ability to request access to your user data through data exports, which may contain your conversations with Claude, uploaded files, and usage patterns. Primary Owners can also remove your access to the Claude for Education account if necessary.

Your organization determines which Claude services and features you can access in your Claude for Education account and they may choose to limit certain functionality.

Governing Agreements

The use of your Claude for Education plan account is governed by the agreement between Anthropic and your university. Please contact your Claude for Education administrator for details of this agreement.

While Anthropic’s Privacy Policy describes how we collect, use and share personal information when acting as a data controller in providing the Claude services to your university, please note that the Anthropic Consumer Terms of Service and Privacy Policy do not apply to the use of the Claude for Education plan where Anthropic acts as the data processor.

Organizational Policies

Your organization may have its own internal policies regarding usage of Claude for Education. Please refer to your university’s policies for guidance.

Questions

If you have any questions about your Claude for Education plan account, we encourage you to contact your university’s administrator(s).

Did this answer your question?