Skip to main content

How do I change my model improvement privacy settings?

This article is about our consumer products such as Claude Free, Pro, Max and when accounts from those plans use Claude Code. For our commercial products such as Claude for Work and the Anthropic API, see here.

If you use our Claude.ai consumer products and would like to change whether you allow us to use your data to improve Claude, you can always update your privacy settings.

If you decide to turn off the model training setting, we will not use any new chats and coding sessions you have with Claude for future model training. Your data will still be included in model training that has already started and in models that have already been trained, but we will stop using your previously stored chats and coding sessions in future model training runs.

Please note: If our safety classifiers flag your conversations, they may still be used to improve our internal trust and safety models, detect harmful content, enforce our policies, or advance our safety research.

Modifying Your Model Improvement Settings on your Desktop or Browser:

To modify your model improvement settings on your computer:

  1. Select your name from your settings menu and click the drop down button

  2. Select Settings, or navigate to here

  3. Select Privacy, or navigate to here

  4. Under Help Improve Claude, click the button to toggle it off/on

Modifying Your Model Improvement Settings on your Mobile Device:

To modify your model improvement settings on your mobile device:

  1. Select your name from your settings menu

  2. Select Settings

  3. Select Privacy

  4. Under Help Improve Claude, click the button to toggle it off/on

Learn more about how your personal data is used for model training here, and how long your personal data is retained for here.

Did this answer your question?