Skip to main content

How does Anthropic Interviewer collect and use my data?

This article is about Anthropic Interviewer, which is a research survey tool running on Claude Free, Pro, Max. Anthropic Interviewer is not currently available for our commercial products such as Claude for Work and the Anthropic API.

Anthropic Interviewer is a tool, powered by Claude, that conducts detailed user research interviews automatically and at scale. Responses enable us to understand the wants and needs of our users as well as gather data for the analysis of AI’s societal and economic impacts. Anthropic Interviewer was built to complement tools like our automated AI analysis tool, which analyzes patterns within conversations with Claude. You can learn more about Anthropic Interviewer here.

  • Learn more about the personal data that Anthropic Interviewer processes for Interviews completed after March 23, 2026 here.

  • Learn more about the personal data that Anthropic Interviewer may have processed for Interviews completed in December 2025 here.

Did this answer your question?