Skip to main content

Export your organization's data

Organization data exports are only available to Team and Enterprise plan Primary Owners. Data exports include conversation data and the user data for your organization. Exports list artifacts as links. Primary Owners and Owners can also let users export their own data. Learn more in the Let users export their own data section below.

If you're an individual Claude user on a Free, Pro, Max, or Ultra plan looking to export your data, see Export your Claude data.

Primary Owners of Team and Enterprise plans can export organization data from Organization settings > Data and privacy on the web app or Claude Desktop.

Important: Data exports don’t include the Word, Excel, PowerPoint, or PDF files that Claude creates. Users can download these files from the chat while they’re available. Enterprise organizations using the Compliance API may also be able to retrieve them. Exports also don’t include security center attestation data.

Follow these steps to export your organization's data:

  1. Click on your initials in the lower left corner of your account.

  2. Click on the "Export Data" button.

Once the export has been processed, you will receive a download link via email.

Important: Messages, files, and projects deleted from your account, either manually by individual users or via enterprise retention settings, will not be included in data exports initiated after the deletion.

Please note:

  • There may be a small delay while the export is generated.

  • The email will be sent to the address associated with your account.

  • You must be signed in to your account to download your data using this link.

  • The download link will expire 24 hours after it's created, and it may work only once, so download the file right away.

  • If your link expires or won't open, you can request a new one by repeating the export process.

If you're an Enterprise Primary Owner looking to export audit logs, see How to access audit logs.


Artifacts in your export

Note: We’re removing artifacts’ saved data from exports. Until this change reaches you, your export may still include it.

Your export includes a list of artifacts with a link to each one. The list can also include details such as title, description, type, dates, view counts, and how many people each artifact is shared with.

The export also includes each shared artifact's Explore status and labels, what your organization features, and hearts users gave, without names. Claude profiles aren't included. They're in each person's own export.

The export doesn’t include artifacts' text, files, saved data, comments, or earlier versions. It also doesn’t include files uploaded to artifacts. The list doesn’t include deleted artifacts or legacy artifacts (made in a chat before September 16, 2026). The text of a legacy artifact is usually in its chat.

To open a link, sign in with an active Claude account that has access to the artifact. A link won’t open if the artifact is no longer available. To keep your own copy, open the artifact, then export or download it, if that’s available. Learn more about viewing and exporting artifacts.

A large export may split the list across several ZIP files. Unzip each file into its own folder, because the parts may overwrite each other.

Important: The list includes users’ private artifacts, but the links don’t give you access to them. You may not be able to open private artifacts that belong to current or former users.

Note: Links don’t open while artifacts are turned off or unavailable for your organization.


Let users export their own data

Owners and Primary Owners can let users in your organization export their own chats without exporting the whole organization.

To turn this on:

  1. In the “Data management” section, turn on “Allow members to export their own data."

Once the setting is on, users export their data from Settings > Privacy in Claude on the web or Claude Desktop. Exports aren’t available in Claude for iOS or Claude for Android. Each export covers the user’s own chats and links to artifacts they own. It doesn’t include the contents of uploaded files. Learn more about exporting your Claude data.

Note: Primary Owners don’t see the personal "Export data" button, even when this setting is on. These roles export the whole organization’s data using the steps above.

Did this answer your question?