Skip to main content

Supplemental Anthropic Interviewer Privacy Policy

Scope

This Supplemental Anthropic Interviewer Privacy Policy applies when you participate in Anthropic research studies, surveys, or interviews (for example, Anthropic Interviewer). It supplements, and should be read together with, the Anthropic Privacy Policy (the “Privacy Policy”). Where this Supplemental Privacy Policy addresses a matter, it applies in addition to the Privacy Policy for that matter.

Capitalized terms used but not defined here have the meanings given in the Privacy Policy.

Personal Data We Collect

Study Participation Data

If you participate in Anthropic research studies, surveys, or interviews, we collect:

  • the responses you provide;

  • any associated survey or study metadata;

  • associated account data; and

  • metadata about your participation (such as timestamps and session identifiers).

We refer to this collectively as “Study Participation Data”.

How We Use Study Participation Data

Study Participation Data may be used to conduct research and for product and model improvement. We may combine Study Participation Data with other data from your account for aggregated analysis. We may publish or otherwise make available aggregated, de-identified, or anonymized findings and responses from our research, including research into how our Services are used and AI safety research.

Study Participation Data may be disclosed to the categories of recipients set out in the Privacy Policy (see “How We Disclose Personal Data” / “Recipients”). In particular, to support open research, and to inform public understanding of these issues we may share Study Participation Data with select third parties such as external researchers or journalists.

Legal Bases for Processing Study Participation Data

Purpose

Type of Data

Legal Basis

To provide, maintain and facilitate optional services and features that enhance platform functionality and user experience

Study Participation Data

Consent (where requested at the point of collection)

Legitimate interests

It is in our and our users’ legitimate interests to expand our product features and deliver additional services that enhance platform functionality and user experience.

To provide you with service updates, communications, and to promote our Services that may be of interest to you

Study Participation Data

Contract (where necessary to perform a contract with you)

Consent (where requested for a specific communication)

Legitimate interests

It is in our legitimate interests to promote our Services and to send direct marketing that may be of interest to you.

To improve the Services and conduct research (excluding model training)

Study Participation Data

Consent (where requested at the point of collection)

Scientific Research

Legitimate interests

It is in our legitimate interests and in the interest of Anthropic users to evaluate the use of the Services and adoption of new features to inform the development of future features and improve direction and development of the Services. Our research also benefits the AI industry and society: it investigates the safety, inner workings, and societal impact of AI models so that artificial intelligence has a positive impact on society as it becomes increasingly advanced and capable.

To improve the Services and conduct research (including model training)

Study Participation Data

Consent (where requested at the point of collection)

Scientific Research

Legitimate interests

It is in our legitimate interests and in the interest of Anthropic users to evaluate the use of the Services and adoption of new features to inform the development of future features and improve direction and development of the Services. Our research also benefits the AI industry and society: it investigates the safety, inner workings, and societal impact of AI models so that artificial intelligence has a positive impact on society as it becomes increasingly advanced and capable.

To prevent and investigate fraud, abuse, and violations of our Usage Policy, unlawful or criminal activity, unauthorised access to or use of personal data or Anthropic systems and networks, to protect our rights and the rights of others, to protect your safety or that of any other person, and to meet legal, governmental and institutional policy obligations

Study Participation Data

Legal obligation

Vital interests

Legitimate interests

It is in our legitimate interests to protect our business, employees and users from illegal activities, inappropriate behaviour or violations of terms that would be detrimental. We also have a duty to cooperate with authorities.

To investigate and resolve disputes

Study Participation Data

Legal obligation

Legitimate interests

It is in our legitimate interests to fully understand and make reasonable efforts to resolve customer complaints in order to improve user satisfaction. We also have a legal obligation in some cases.

To investigate and resolve security issues

Study Participation Data

Legal obligation

Legitimate interests

It is in our legitimate interests to protect user data and our systems from intrusion or compromise through monitoring and swift response. We also have a legal obligation to provide adequate security safeguards.

To enforce our Terms of Service and similar terms and agreements, including our Usage Policy.

Study Participation Data

Contract

Legitimate Interests

In certain circumstances outside of the performance of our contract with you, we may rely on legitimate interests. It is in our legitimate interests to enforce the rules and policies governing use of our services, to maintain intended functionality and value for users. We aim to provide a safe, useful platform.

7. Your Rights, Retention, International Transfers, and Contact7

For information on your rights and how to exercise them, how long we retain personal data, international data transfers, and how to contact us (including our Data Protection Officer), please see the corresponding sections of the Privacy Policy. To exercise your rights, you can submit a request by emailing us at [email protected].

Did this answer your question?