Skip to main content

Anthropic Interviewer sessions completed after March 23, 2026

This article is about Anthropic Interviewer, which is a research survey tool running on Claude Free, Pro, Max. Anthropic Interviewer is not currently available for our commercial products such as Claude for Work and the Anthropic API.

If you completed an Anthropic Interviewer session on or after March 23, 2026, this article describes how we collect and use your responses. For sessions completed in December 2025, see this article.

When you participate in an Anthropic Interviewer session, we collect the responses you provide during the interview, any associated survey or study metadata, associated account data, and metadata about your participation (such as timestamps and session identifiers). We refer to this information collectively as “Study Participation Data”. You can learn more about how we handle this data in the Supplemental Anthropic Interviewer Privacy Policy.

We may publish and share aggregated or de-identified research summaries. We may also publish and share your de-identified responses, consistent with the choices you make during a session, where applicable. Your responses and account information may also be used for research and improvements.

In particular, to support open research, and to inform public understanding of these issues we may share Study Participation Data with select third parties such as external researchers or journalists, again, consistent with the choices you make during a session, where applicable.

To better understand how the perspectives you share relate to the ways people use Claude, we may combine your interview responses with aggregated, privacy-preserving summaries of your Claude usage data. This analysis is done using automated techniques that group related responses together. Additionally, if you participate in more than one Anthropic Interviewer study, we may analyze your responses together to understand how perspectives change over time.

We may email you to share published findings or insights from research interviews you've participated in with you.

Anthropic workers with a need to know will be able to access your Study Participation Data. Additionally, as with any conversation with Claude, Anthropic Interviewer sessions may be reviewed by our Trust and Safety team if flagged for review under our Usage Policy.

Did this answer your question?