Skip to main content

Anthropic Interviewer sessions completed in December 2025

This article is about Anthropic Interviewer, which is a research survey tool running on Claude Free, Pro, Max. Anthropic Interviewer is not currently available for our commercial products such as Claude for Work and the Anthropic API.

If you completed an Anthropic Interviewer session in December 2025, this article describes how we collect and use your responses. For sessions completed after March 23, 2026, see this article.

If you completed an Anthropic Interviewer session in December 2025, we will use your survey responses to conduct research, improve our models and services, and publish our results in accordance with how we use Feedback data. The contents of your interview will be stored in our secured back-end for up to 5 years.

If you’ve enabled Memory, Claude may access information from your previous conversations during the interview. Your interview responses will not be added to your Memory or used to personalize future conversations with Claude.

If our product and research teams review your Anthropic Interview responses directly, the responses will be de-identified from your user ID (e.g., email address) during review. If we analyze responses in conjunction with identifiable account information, it will be done so in an anonymized manner (for example, using aggregation or a similar privacy-preserving technique).

Only Anthropic personnel with a need to know will be able to access your data. As with any conversations with Claude, Anthropic Interviewer results may be reviewed by our Trust and Safety team if flagged for violating our Usage Policy. We may email you one follow-up email to share the published findings from each research interview that you partake in.

Did this answer your question?