Skip to main content

Privacy rights requests relating to Anthropic’s training data

This article is about our consumer products such as Claude Free, Pro, Max and when accounts from those plans use Claude Code. For our commercial products such as Claude for Work and the Anthropic API, see here.

This article explains how to make a privacy rights request about personal data that may be contained in the material we use to develop and train our AI models - for example, data we obtain from public websites. If you are a Claude user and want information on how to change your model improvement privacy settings, see here.

Large language models such as Claude are ‘trained’ on a variety of content such as text, images, and multimedia so that they can learn the patterns and connections between words and content. When we gather this material we are not looking for information about particular individuals, but some of it will incidentally contain personal data; for example, names, contact information, and work or biographical details.

Under laws like the GDPR and UK GDPR, individuals have certain rights related to their personal data, such as the right to object to the processing of their personal data, or to request erasure or correction of their personal data. For more details, see our Non-User Privacy Policy.

If we incidentally collect personal data in our training data, we do not link it to a specific individual. Models do not store text like a database, and they do not have access to or pull from the original training data once the models have been trained. As a result, there are limitations on our ability to identify information from our training data that relates to a specific individual in response to a rights request.

We use techniques that can reduce the likelihood of data from our training data being reproduced by Claude. However, if you have a concern about your personal data being included in a response provided by Claude, you can contact us. To help us assess your request, please give us as much relevant detail as you can. This should include information such as your name, email address, screenshots or details of the response that shows your personal data, the prompt used, or the URLs referenced. We’ll consider the specific circumstances of your request in accordance with local legal requirements.

Privacy rights are not absolute and we may decline a request if we have a lawful reason for doing so, for example if there is a public interest in the information staying available. If you feel we have not adequately addressed your request, you have the right to lodge a complaint with your local supervisory authority.

Did this answer your question?