Skip to main content

Anthropic Interviewer sessions completed after September 29, 2026

This article is about Anthropic Interviewer, which is a research survey tool running on our consumer products such as Claude Free, Pro, and Max. Anthropic Interviewer is not currently available for our commercial products such as Claude for Work and the Anthropic API.

If you completed an Anthropic Interviewer session on or after September 29, 2026, this article describes how we collect and use your responses. For sessions completed at other times, see this article.

When you participate in an Anthropic Interviewer session, we collect the responses you provide during the interview, any associated survey or study metadata, associated account data, and metadata about your participation (such as timestamps and session identifiers). We refer to this information collectively as “Study Participation Data”. You can learn more about how we handle this data in the Privacy Policy.

Your responses and account information may also be used for research and improvements. We may publish and share aggregated or de-identified research summaries. We may also publish and share your de-identified responses, consistent with the choices you make during a session, where applicable.

In particular, to support open research, and to inform public understanding of these issues we may share Study Participation Data with select third parties such as external researchers or journalists, again, consistent with the choices you make during a session, where applicable.

We may also give you the option to make your interview publicly available. If you choose to make your interview publicly available, we may publish it to support open research and public understanding of these issues. If we share or publish the interview externally, we will first de-link it from your Claude account information. We may decide not to share or publish an interview, for example if it does not meet our criteria. You can read more about these choices, including the risks of publishing your interview, in this blog post.

To better understand how the perspectives you share relate to the ways people use Claude, we may combine your interview responses with aggregated, privacy-preserving summaries of your Claude usage data. This analysis is done using automated techniques that group related responses together. Additionally, if you participate in more than one Anthropic Interviewer study, we may analyze your responses together to understand how perspectives change over time.

If you've enabled Memory, your interview responses may be added to your Memory or used to personalize future conversations with Claude, consistent with the choices you make during a session.

We may contact you about your transcript, and to share published findings or insights from research interviews you've participated in.

Anthropic workers with a need to know will be able to access your Study Participation Data. Additionally, as with any conversation with Claude, Anthropic Interviewer sessions may be reviewed by our Trust and Safety team if flagged for review under our Usage Policy.

Depending on where you live, you may have rights in relation to your Study Participation Data, such as the right to access or delete it. You can learn more about these rights and how to exercise them in our Privacy Policy, or contact us. If you request deletion, we will delete your transcript from our internal stores and, if you consented to public release, our public repository. Please note that, if you consented to public release, we are not able to guarantee that this deletes all copies of your transcript. For example, in between publicly releasing your transcript and removing it from the public repository, other people may have accessed your transcript from the public repository and created copies of it.

Did this answer your question?