Skip to main content

How do I view and sign your Data Processing Addendum (DPA)?

Updated yesterday

This article is about our commercial products (e.g. Claude for Work, Claude API). For our consumer products (e.g. Claude Free, Claude Pro), see here.

Anthropic’s DPA with Standard Contractual Clauses (SCCs) is automatically incorporated into our Commercial Terms of Service, and can be viewed here. When you accept Anthropic’s Commercial Terms of Service, you also accept our DPA.

Important note for third-party platform users: If you access Claude via a third-party platform or service provider, your use of Claude in those cases is governed by the third-party platform's terms of service.

Did this answer your question?