Skip to main content

Deleting commercial Anthropic accounts

Updated over a month ago

This article explains what happens to projects and chats when a member is removed from your Team or Enterprise plan organization.

This article is about our commercial products such as Claude for Work and the Anthropic API. For our consumer products such as Claude Free, Pro, Max and when accounts from those plans use Claude Code, see here.

Deleting individual accounts within an organization

If you are a Claude for Work, Claude for Enterprise or Console user, you will need to contact your accounts primary owner, owner, or account manager to have your account deleted.

Deleting organization-level accounts

For help with deleting your organization’s Claude for Work (Team and Enterprise Plans) or API account, please reach out to our Support team. Note that organization level account deletion requests must be made by your accounts Primary Owner.

Will a user’s projects still be accessible after removing them?

Once a user is removed from your Team or Enterprise organization, whether remaining members can access their projects or not depends on the project's visibility settings.

Private projects

If the project’s visibility was set to private, other members of the organization will not be able to access it once the team member has been removed from the account. If a team member knows they're working on something in a private project they want to pass on, they will need to adjust the project’s permissions so either everyone in the organization can edit it, or invite specific users and grant them "Can edit" permissions.

Shared projects

If a deleted team member shared their project with the entire organization, it will appear under the "Team" tab where remaining members can view or edit the project, depending on their permissions. If the deleted team member shared the project with specific users only, it will appear under the "Shared with me" tab for those specific users after the member is removed from the organization.

Will a user’s chats still be accessible after removing them?

When a user is removed from your Team or Enterprise organization, remaining members will no longer be able to access their chats. This applies to chat snapshots that are shared with the organization. After the user who created the chat is removed, remaining members will see this message when they try to access any shared chat URLs: "Conversation not found. The requested conversation either doesn't exist or you don't have permission to access it."

Note that the removed user’s data will still be included in any data exports run by your organization’s Primary Owner. For Enterprise organizations specifically, the removed user’s data will still be subject to any configured custom data retention settings.

What happens if a member is re-added to an organization?

If a team member is removed and later added back to the same organization using the same email address:

  • Previous chats will be restored

  • Previous projects and their associated chats will not be restored—including private projects they created

While the Primary Owner can always export the member's project data and chats (note that custom data retention settings may impact this), there's no way to restore or transfer these previous projects or associated chats back to the user's account when they're added back with the same email.

To learn more about Anthropic’s data retention periods see here.

Did this answer your question?