Skip to main content

How long do you store my organization’s data?

This article is about our commercial products such as Claude for Work and the Anthropic API. For our consumer products such as Claude Free, Pro, Max and when accounts from those plans use Claude Code, see here.

Standard Retention Timeframe

For Anthropic API users, we automatically delete inputs and outputs on our backend within 30 days of receipt or generation, except:

  • When you use a service with longer retention under your control (e.g. Files API)

  • When you and we have agreed otherwise (e.g. zero data retention agreement)

  • If we need to retain them for longer to enforce our Usage Policy (UP)

  • In compliance with the law

If you use our other commercial products (e.g. Claude for Work, Claude for Enterprise, Anthropic Console, etc.) that allow you to save and continue conversations with Claude, we retain your chats and coding sessions in the product to provide you with a consistent product experience.

You control your conversations and can delete your chats anytime from your dashboard. When you delete a conversation it’s:

  • Removed from your chat history immediately

  • Deleted from our back-end storage systems within 30 days

Incognito chats are automatically deleted within 30 days unless flagged as a Usage Policy violation. Learn more about Incognito chats for your organization.

Usage Policy Violations

We retain inputs and outputs for up to 2 years and trust and safety classification scores for up to 7 years if your chat is flagged by our trust and safety classifiers as violating our Usage Policy.

Feedback Data

Where you have provided feedback to us (e.g. by submitting feedback through our thumbs up/down button or sent bug reports), we retain data associated with that submission for 5 years. Learn more.

In all cases, we may retain your chats or sessions as required by law or as necessary to combat violations of our Usage Policy. If permitted in your contract with us, we may anonymize your organization’s data for research or statistical purposes, in which case we may retain this information for longer.

For more information about our privacy practices, please see our Trust Center and Data Processing Addendum.

Did this answer your question?