Skip to main content

Is my data used for model training?

Updated today

This article is about our commercial products such as Claude for Work and the Anthropic API. For our consumer products such as Claude Free, Pro, Max and when accounts from those plans use Claude Code, see here.

By default, we will not use your inputs or outputs from our commercial products (e.g. Claude for Work, Anthropic API, Claude Gov, etc.) to train our models.

If you explicitly report feedback or bugs to us (e.g. via our thumbs up/down feedback button), or otherwise choose to allow us to use your data, then we may use your chats and coding sessions to train our models.

To find out more information regarding your use of an Anthropic commercial offering, or if you would like to know how to contact us regarding a privacy related topic, see our Trust Center and Commercial Terms.

Feedback

When you provide us feedback via our thumbs up / down button, we will store the entire related conversation, including any content, custom styles, conversation preferences, or model settings, in our secured back-end for up to 5 years. Feedback data does not include raw content from connectors (e.g. Google Drive), including remote and local MCP servers, though data may be included if it’s directly copied into your conversation with Claude.

We de-link your feedback from your user and customer IDs before it’s used by Anthropic. We may use your feedback to analyze the effectiveness of our services, conduct research, study user behavior, and train our AI models as permitted under applicable laws. We do not combine your feedback with your other conversations with Claude.

Here’s an example of what you’ll see when using the thumbs up/thumbs down button to provide a feedback report from claude.ai:

Disabling Feedback

As a Primary Owner or Owner of a Team or Enterprise plan, you can disable the ability for members of your organization to submit feedback to Anthropic via the thumbs up / down button using the Rate chats setting, under Organization settings > Data and Privacy:

To disable feedback in the Workbench, navigate to Settings -> Privacy (only available to Org Admins):

Did this answer your question?