Skip to main content

Can you delete data that I sent via API?

This article is about our commercial products such as Claude for Work and the Anthropic API. For our consumer products such as Claude Free, Pro, Max and when accounts from those plans use Claude Code, see here.

Deleting and Renaming Individual Conversations

For paid API customers, we do not support ad hoc deletion. See here for more information on our data retention practices. We do not use API data for training (unless you have an agreement with us that states otherwise).

Did this answer your question?