Skip to main content

Can you delete data sent via Claude?

Updated over a month ago

This article is about our consumer products such as Claude Free, Pro, Max and when accounts from those plans use Claude Code. For our commercial products such as Claude for Work and the Anthropic API, see here.

If you use our consumer offerings (e.g. Free Claude.ai, Claude Pro plan), your prompts and conversations will remain available to you in your dashboard so that you can see your conversation history. You have control to delete your conversations, which will be immediately deleted from your conversation history and automatically deleted from our back-end within 30 days. Learn more here.

Note that we also retain data in our backend systems for the amount of time specified in our Privacy Policy unless required to enforce our Usage Policy, address Terms of Service or policy violations, or as required by law. Learn more about our retention periods by visiting our Privacy Center.

For more information on data retention and deletion, see our Trust Center and Privacy Policy.

Did this answer your question?