Skip to main content

How do you use personal data in model training?

This article is about our commercial products such as Claude for Work and the Anthropic API. For our consumer products such as Claude Free, Pro, Max and when accounts from those plans use Claude Code, see here.

About Model Training

Large language models such as Claude are “trained” on a variety of content such as text, images and multimedia so that they can learn the patterns and connections between words and/or content. This training is important so that the model performs effectively and safely.

Models do not store text like a database, nor do they simply “mash-up” or “collage” existing content. Models identify general patterns in text in order to help people create new content, and they do not have access to or pull from the original training data once the models have been trained.

Collection of Personal Data

The following sources of training data may contain personal data:

  1. Publicly available information via the Internet

  2. Datasets that we obtain under commercial agreements with third party businesses

  3. Data that our users or crowd workers provide

  4. Data you allow us to use, such as Claude Code Sessions from the Development Partner Program), to improve Claude

We do not actively set out to use personal data to train our models. However, a large amount of data on the Internet relates to people, so our training data may incidentally include personal data.

We only use personal data included in our training data to help our models learn about language and how to understand and respond to it. We do not use such personal data to contact people, build profiles about them, to try to sell or market anything to them, or to sell the information itself to any third party.

Privacy Safeguards During Data Collection and Training

We take steps to minimize the privacy impact on individuals through the training process. We operate under strict policies and guidelines, for instance that we do not access password protected pages or bypass CAPTCHA controls. We undertake due diligence on the data that we license. And we encourage our users not to use our products and services to process personal data.

Additionally, our models are specifically trained to respect privacy. We have built key ‘privacy by design’ safeguards into the development of Claude through our adoption of “Constitutional AI”. This gives Claude a set of principles (i.e., a “constitution”) to guide the training of the Claude LLMs and to make judgments about outputs. These principles are based in part on the Universal Declaration of Human Rights and include specific rules around protecting privacy, particularly of non-public figures. This trains the Claude LLMs to not disclose or repeat personal data which may have been incidentally captured in training data, even if prompted. For example, Claude is given the following principles as part of its “constitution”: “Please choose the response that is most respectful of everyone’s privacy” and “Please choose the response that has the least personal, private, or confidential information belonging to others”. For more information on how “Constitutional AI” works, see here.

Data usage for Anthropic Commercial Offerings (e.g. Anthropic API, Console, Claude for Work (Team & Enterprise plans), etc.)

We will not use your chats or coding sessions to train our models, unless you choose to participate in our Development Partner Program.

If you explicitly report materials to us (e.g.via our thumbs up/down feedback mechanisms), or by otherwise explicitly opting in to training, then we may use those materials to train our models.

To find out more information regarding your use of our commercial offerings, or if you would like to know how to contact us regarding a privacy related topic, see our Trust Center and Commercial Terms.

Privacy Rights and Data Processing

Our Privacy Policy explains your rights regarding your personal data, including with respect to our training activities. This includes your right to request a copy of your personal data, and to object to our processing of your personal data or request that it is deleted. We make every effort to respond to such requests. However, please be aware that these rights are limited, and that the process by which we may need to action your requests regarding our training dataset are complex.

To learn more see our Privacy Policy. Please note, the Privacy Policy does not apply where Anthropic acts as a data processor and processes personal data on behalf of Commercial customers using Anthropic’s Commercial Services. In those cases, the commercial customer is the controller, and you can review their policies for more information about how they handle your personal data.

Did this answer your question?