Skip to main content

Where are your servers located? Do you host your models on EU servers?

This article is about our commercial products such as Claude Enterprise and the Anthropic API. For our consumer products such as Claude Free, Pro, Max and when accounts from those plans use Claude Code, see here.

Anthropic utilizes multiple cloud service providers to process customer data, as documented in our Subprocessor list. By default, we may route customer traffic to select countries in the US, Europe, Asia and Australia, unless otherwise agreed upon or at your instructions. Learn more about selecting your traffic routing location for Claude Developer Platform users here, and more about selecting your traffic routing location for Enterprise Plan users on usage-based billing here. Note that data is stored in the US. We may also process data for internal processes (such as safety-related review, product support, or incident response) in countries where we or our affiliates operate.

To receive proactive updates of where we or our Subprocessors operate, please subscribe to our Trust Center News Feed.

Did this answer your question?