Skip to main content

I think a user is infringing my copyright. How do I report it?

If you believe someone using Claude is infringing your copyright, you can send us notice of the alleged infringement and we'll take appropriate action under the U.S. Digital Millennium Copyright Act (DMCA) or applicable local copyright laws, as well as the EU Digital Services Act, which may include restricting or terminating, in appropriate circumstances, the accounts of repeat infringers. Notices can be submitted through this form or by mail to the address below:

Anthropic PBC

548 Market Street

PMB 90375

San Francisco, CA 94104-5401

Attn: Legal / Copyright Agent

Phone: (415) 326-6303

Written claims concerning copyright infringement must contain the following information:

  • A physical or electronic signature of the person authorized to act on behalf of the owner of the copyright interest;

  • A description of the copyrighted work that you allege has been infringed upon;

  • A description of where the material that you alleged is infringing is located on the platform;

  • Your contact information, such as your address, telephone number, and e-mail address;

  • A statement by you that you have a good-faith belief that the disputed use is not authorized by the copyright owner, its agent, or the law; and

  • A statement by you, made under penalty of perjury, that the above information in your notice is accurate and that you are the copyright owner or authorized to act on the copyright owner’s behalf.

After you file

Where possible, we'll confirm we received your notice, review it, and tell you our decision. If we act on a report, we notify the affected user, where we can identify them, and give them the reasons for our action. If we act on your report, we may tell the affected user the name of the rightsholder and the work you identified.

How to appeal

If we took action on your content or account as a result of a copyright report, you can submit an appeal or, where available, a counter-notification. You received instructions on how to do that in the communications you received about the action taken. If you are uncertain about whether you should appeal or submit a counter-notification, you may want to consult a lawyer. If you filed a report and disagree with our decision, the decision notice we sent you explains the review options available to you.

Rightsholders with concerns under the EU AI Act Code of Practice: see our Code of Practice complaints form on our EU point of contact page.

Did this answer your question?