This article is about our commercial products such as Claude for Work and the Anthropic API. For our consumer products such as Claude Free, Pro, Max, Ultra and when accounts from those plans use Claude Code, see here.
For Claude Enterprise features to be covered under a Business Associate Agreement (BAA), the Primary Owner of the organization must activate HIPAA compliance in the HIPAA-ready Claude Enterprise organization settings under “Data and privacy” and accept Anthropic's BAA. Standard Claude Enterprise plans do not include BAA coverage without action from a Primary Owner. For Claude Code (local mode) and Claude Cowork (local mode) to be covered, the Primary Owner must also apply the HIPAA configuration to both products. See Unified Claude Coverage for HIPAA customers.
Anthropic provides a BAA covering our HIPAA-ready services, such as use of our first-party API, Claude in Microsoft Foundry, or Enterprise plans. Claude Enterprise Primary Owners can accept the BAA directly when activating HIPAA compliance in the organization settings under “Data and privacy.”
Important: To use the 1P API with PHI, your organization’s Primary Owner will need to sign a BAA and then reach out to your Anthropic contact or our Sales team to get this turned on.
For clarity, the BAA only covers the single organization that accepted it, and excludes features such as Claude Console, Cowork in the cloud, or features currently in beta such as Claude in Office, Claude Design, Claude Slides, and Claude Docs. As part of the BAA, customers of Anthropic’s HIPAA-ready services are subject to certain configuration requirements and limitations on what features/integrations are available.
Not all API features are covered. See the Implementation Guide for the full list of eligible and non-eligible features.
Important: Covered Models require 30-day data retention and aren't available with zero data retention (ZDR) enabled unless Anthropic has expressly authorized it for your organization. With the HIPAA configuration applied to Claude Code (local mode) and Claude Cowork (local mode) on a HIPAA-ready Enterprise plan, members can use Covered Models in both products under the BAA. Claude Code can't use Covered Models while your organization has ZDR for Claude Code, unless Anthropic has expressly authorized it for your organization.
Below is a breakdown of what’s covered under the BAA, by feature and product surface. This article covers:
Claude Enterprise features
Claude Code and Claude Cowork features
API features
Messages API features
Product BAA coverage by surface
See Manage local session data for what Claude Code stores on a member's computer and how to delete it. For Cowork, see Manage Cowork data on each computer.
What’s covered under Anthropic’s BAA
Claude Enterprise features
Claude Enterprise Feature | Availability |
Chat | ✅ Covered as Eligible Services under Anthropic BAA* |
Projects (in chat) | ✅ Covered as Eligible Services under Anthropic BAA* ⚠️ Applies to projects in chat only. Does not include projects in other products, which are not covered, even if accessible in your organization. |
Artifacts (in chat) | ✅ Covered as Eligible Services under Anthropic BAA* ⚠️ Applies to artifacts in chat only. Does not include published artifact pages or artifacts in Cowork (local mode) or Code (local mode), which are not covered, even if accessible in your organization. |
File creation & code execution | ✅ Covered as Eligible Services under Anthropic BAA* ⚠️ Excluding network access and use of external websites |
Voice | ✅ Covered as Eligible Services under Anthropic BAA* |
Web Search | ✅ Covered as Eligible Services under Anthropic BAA* |
Research | ✅ Covered as Eligible Services under Anthropic BAA* |
Skills | ⚠️ Available to use but not covered under Anthropic's BAA. Administrators who enable this feature are responsible for ensuring their workforce uses it in compliance with applicable legal obligations. Off by default in organizations that have enabled HIPAA. An Owner can turn on Skills in Organization settings > Plugins & skills, in the "Policy" tab. The "Skills and plugins" table in this article lists each kind of skill. |
MCPs / Connectors | ⚠️ Available to use but sending data to 3rd parties via this feature isn’t covered under Anthropic’s BAA. Administrators who enable these features are responsible for ensuring their workforce uses them in compliance with applicable legal obligations. |
Enterprise Search / “Ask Your Org” | ⚠️ Available to use but sending data to 3rd parties via this feature isn’t covered under Anthropic’s BAA. Administrators who enable this feature are responsible for ensuring their workforce uses it in compliance with applicable legal obligations. |
Claude in Chrome | ⚠️ Available to use but sending data to 3rd parties via this feature isn’t covered under Anthropic’s BAA. Administrators who enable this feature are responsible for ensuring their workforce uses it in compliance with applicable legal obligations. Off by default in organizations that have enabled HIPAA. An Owner can turn on Claude in Chrome in Organization settings > Claude in Chrome. |
Cowork in Claude Desktop | ✅ Covered as Eligible Services under Anthropic BAA*, with the HIPAA configuration applied to Claude Code (local mode) and Cowork (local mode)
⚠️ Without that configuration, available to use but not covered under Anthropic's BAA |
Cowork in the cloud | ⚠️ Available to use but not covered under Anthropic's BAA
❌ Not available with the HIPAA configuration applied to Claude Code (local mode) and Cowork (local mode) |
Dispatch | ⚠️ Available to use but not covered under Anthropic's BAA
❌ Not available with the HIPAA configuration applied to Claude Code (local mode) and Cowork (local mode) |
Claude for Microsoft 365 | ⚠️ Available to use but some features are in beta and not covered under Anthropic’s BAA. Administrators who enable this feature are responsible for ensuring their workforce uses it in compliance with applicable legal obligations. |
Claude Design [beta] | ❌ Not available yet for HIPAA-ready organizations |
Claude Slides [beta] | ❌ Not available yet for HIPAA-ready organizations |
Claude Docs [beta] | ❌ Not available yet for HIPAA-ready organizations |
*Covered under versions of the BAA accepted after 12/2/25
Claude Code and Claude Cowork features
Use these tables to check whether you can use a Claude Code or Cowork feature to process protected health information (PHI).
The tables apply to a Claude Enterprise organization that has the HIPAA configuration applied. The HIPAA configuration is an organization setting that brings Claude Code (local mode) and Cowork (local mode) under your Business Associate Agreement (BAA) with Anthropic. "Local mode" means a session that runs on a member's own computer, in one of these places:
Claude Code in the terminal
Claude Code in the Code tab of Claude Desktop
Cowork in Claude Desktop
Note:
If your organization hasn't applied the configuration, see Coverage without the HIPAA configuration.
If you want to apply the configuration, see Unified Claude Coverage for HIPAA customers.
If you need the contractual list of Eligible Services, see the Implementation Guide for HIPAA Entities on the Anthropic Trust Center.
Each table has two columns for every feature. "Availability" says whether members can use the feature. "Coverage under your BAA" says whether your BAA covers it. Check both, because a feature can be available and still not be covered.
Important: Process PHI only with a feature marked ✅ Covered.
Availability and coverage values
Some cells in the "Availability" column add a condition, or name the settings page where an Owner of your organization turns the feature on. Every cell starts with one of these values:
Available: Members can use the feature without any action from an Owner. A feature inside Cowork or the Code tab becomes available after an Owner turns on Cowork or the Code tab.
Off until an Owner turns it on: The feature is off by default. An Owner can turn it on in Organization settings.
Not available: The feature is off, and no setting turns it on.
Every cell in the "Coverage under your BAA" column starts with one of these values:
✅ Covered: Your BAA covers the feature, so members can use it to process PHI. Covered means only that your BAA applies. Whether to allow a feature, such as bypass permissions mode, is your organization's decision.
⚠️ Not covered: Members can use the feature, right away or after an Owner turns it on, but your BAA doesn't cover it. Keep PHI out of it.
❌ Not available: The feature isn't available while the HIPAA configuration is applied, so the question of coverage doesn't come up.
Some features that aren't covered are available without any action from an Owner, such as the VS Code and JetBrains extensions and local MCP servers. If you're an Owner, tell members to keep PHI out of every feature marked both Available and Not covered in the tables below.
Where members run Claude Code and Cowork
The table lists the three places that count as local mode, and the other ways members can run Claude Code.
Feature | Availability | Coverage under your BAA |
Claude Code in the terminal | Available to members whose seat includes Claude Code | ✅ Covered, when members sign in with their Claude Enterprise account and Claude Code connects directly to Anthropic, not through a cloud provider or gateway |
Claude Code in the Code tab of Claude Desktop | Off until an Owner turns on Desktop in Organization settings > Claude Code | ✅ Covered |
Cowork in Claude Desktop | Off until an Owner turns it on in Organization settings > Cowork | ✅ Covered |
Claude Code extensions for VS Code and JetBrains | Available. These sessions get the HIPAA configuration | ⚠️ Not covered. The extensions run on a member's computer, but Claude Code (local mode) includes only the terminal and the Code tab |
Claude Code through Amazon Bedrock, Google Cloud's Agent Platform, or Microsoft Foundry | Available. These sessions run without the HIPAA configuration | ⚠️ Not covered. Claude Code (local mode) is covered only when Claude Code connects directly to Anthropic, not through a cloud provider or gateway |
Claude Code through an LLM gateway or a custom base URL | Available. These sessions run without the HIPAA configuration | ⚠️ Not covered |
Claude Code with a Claude Console API key, when the Claude Console organization has zero data retention (ZDR) enabled | Available. These sessions run without the HIPAA configuration | ✅ Covered through ZDR, not through the HIPAA configuration |
Claude Code with a Claude Console API key, when the Claude Console organization doesn't have ZDR enabled | Available. These sessions run without the HIPAA configuration | ⚠️ Not covered |
Cloud and remote features
The table lists the features that run a session in the cloud or control a session remotely. None of them are available while the HIPAA configuration is applied.
Feature | Availability | Coverage under your BAA |
Claude Code cloud sessions, whether started from Claude Code on the web, Claude Desktop, or | Not available | ❌ Not available |
Claude Code in the Claude mobile app | Not available | ❌ Not available |
Cowork in the cloud, which members start on the web or in the Claude mobile app | Not available | ❌ Not available |
Claude Code Remote Control, which continues a local session from a phone or browser | Not available | ❌ Not available |
Computer access, which lets sessions and scheduled tasks that run in the cloud use a linked computer's files, apps, and browser | Not available | ❌ Not available |
Dispatch, the Cowork agent that runs tasks in the background | Not available | ❌ Not available |
Scheduled tasks that run in the cloud | Not available | ❌ Not available |
Claude Code Review, which reviews GitHub pull requests | Not available | ❌ Not available |
Claude Security, the managed service that monitors repositories | Not available | ❌ Not available |
Self-hosted environments, which run cloud sessions on your own infrastructure | Not available | ❌ Not available |
Session sharing links | Not available | ❌ Not available |
Tools, models, and memory in a session
The table lists what Claude and members can use inside a Claude Code (local mode) or Cowork (local mode) session.
Feature | Availability | Coverage under your BAA |
Web search | Available in Claude Code. In Cowork, off until an Owner turns on Web search in Organization settings > Capabilities | ✅ Covered |
Web fetch, where Claude retrieves a URL | Not available | ❌ Not available |
Computer use, where Claude controls the screen | Not available | ❌ Not available |
Built-in browser in Cowork and the Code tab | Not available. The Code tab's Preview pane still opens local development servers | ❌ Not available |
Screenshot capture into Cowork | Not available | ❌ Not available |
Developer mode in Claude Desktop | Not available | ❌ Not available |
Covered Models, such as Claude Fable 5. These are the models that need 30-day data retention | Available. Not available in Claude Code while your organization has zero data retention (ZDR) for Claude Code, unless Anthropic has expressly authorized it for your organization | ✅ Covered |
Voice dictation, transcription, voice mode, and read-aloud | Available | ✅ Covered |
Fast mode in Claude Code, in research preview | Off until an Owner turns it on in Organization settings > Claude Code. Applying the configuration doesn't change this setting | ⚠️ Not covered |
Dynamic workflows, which run many subagents from a script | Off until an Owner turns it on in Organization settings > Claude Code | ✅ Covered |
Scheduled tasks in Cowork and the Code tab, which run on the member's computer | Available | ✅ Covered |
Auto memory in Claude Code, and project memory in Cowork | Available. Memory stays on the member's computer until someone deletes it, and it isn't synced to the member's account | ✅ Covered |
Permission modes
The table lists the modes that let Claude act with fewer approvals from the member.
Feature | Availability | Coverage under your BAA |
"Automatically approve" mode in Cowork | Off until an Owner turns it on in Organization settings > Capabilities | ✅ Covered |
Bypass permissions mode in the terminal and the Code tab | Available, unless managed settings turn it off | ✅ Covered |
"Skip all approvals" mode in Cowork | Not available | ❌ Not available |
Connectors, MCP servers, and desktop extensions
The table lists the features that connect Claude to other tools. Your BAA doesn't cover any of them, even after an Owner turns them on.
Feature | Availability | Coverage under your BAA |
Connectors, including Google Drive, Gmail, Google Calendar, and custom connectors | Off until an Owner turns each one on in Organization settings > Connectors | ⚠️ Not covered |
The built-in GitHub integration | Off until an Owner turns it on in Organization settings > Connectors | ⚠️ Not covered |
Local MCP servers, which a member configures on their own computer | Available, unless managed settings or the Claude Desktop policy turn them off | ⚠️ Not covered |
Desktop extensions | Off until an Owner adds each one to the Desktop extension allowlist in Organization settings > Connectors | ⚠️ Not covered |
Claude in Chrome | Off until an Owner turns it on in Organization settings > Claude in Chrome | ⚠️ Not covered |
Claude's suggestions of connectors to add | Not available | ❌ Not available |
Claude's suggestions of skills and plugins | Off until an Owner turns on Skills | ⚠️ Not covered |
Skills and plugins
The table lists each kind of skill and plugin. Several rows depend on one setting named Skills, which an Owner turns on or off in Organization settings > Plugins & skills, in the "Policy" tab.
Skill and plugin security scanning isn't available while the HIPAA configuration is applied. Review each skill and plugin before you provide it to members.
Feature | Availability | Coverage under your BAA |
Skills that ship with Claude Code | Off until an Owner turns on Skills | ⚠️ Not covered |
Skills in a member's Claude account, uploaded by the member or provided by the organization | Off until an Owner turns on Skills | ⚠️ Not covered |
Organization plugin marketplace | Off until an Owner turns on Skills | ⚠️ Not covered |
Skills and plugins stored on the member's computer | Available in the terminal and the Code tab, unless managed settings turn them off. In Cowork, off until an Owner turns on Skills | ⚠️ Not covered |
Creating skills in Claude and Cowork | Off until an Owner turns on Skills and User-created skills in the "Policy" tab | ⚠️ Not covered |
Skill sharing with one member or the whole organization | Off until an Owner turns on skill sharing in the "Policy" tab | ⚠️ Not covered |
Skill sharing with a group | Off until an Owner turns on Share with groups in the "Policy" tab | ⚠️ Not covered |
Record a skill in Cowork, where Claude watches the screen | Not available | ❌ Not available |
Other Claude products
The table lists Claude products other than Claude Code and Cowork. Your BAA doesn't cover any of them.
Feature | Availability | Coverage under your BAA |
Claude Tag, which works in Slack | Not available | ❌ Not available |
Claude Design (claude.ai/design) | Off until an Owner turns it on in Organization settings | ⚠️ Not covered |
Claude Science, in beta | Off until an Owner turns it on in Organization settings | ⚠️ Not covered |
Export, sharing, and feedback
The table lists features that send session content out of Claude Code or Cowork. None of them are available while the HIPAA configuration is applied. OpenTelemetry export stays available (see Monitoring and audit).
Feature | Availability | Coverage under your BAA |
Publishing and sharing artifacts, including public links | Not available | ❌ Not available |
Session transcript export from Claude Desktop | Not available | ❌ Not available |
Uploading files from a Claude Code session to a member's Claude account | Not available | ❌ Not available |
Feedback, bug reports, ratings, and surveys | Not available | ❌ Not available |
Crash and error reports to third-party tools | Not available | ❌ Not available |
Monitoring and audit
The table lists the ways your organization can review sessions and usage.
Feature | Availability | Coverage under your BAA |
Claude Code (local mode) and Cowork (local mode) sessions in the Compliance API | Available when the Compliance API is turned on for your organization. Sessions are readable for up to 30 days. Claude Code sessions aren't captured while your organization has ZDR for Claude Code | ✅ Covered |
OpenTelemetry export to your own monitoring tools | Available. By default, Cowork events include session content. Content capture shows how to leave it out | ⚠️ Not covered. The data you export is your organization's responsibility |
Claude Code usage analytics | Not available | ❌ Not available |
Usage reports in the terminal: /usage, /stats, and /insights | Available | ✅ Covered |
Coverage without the HIPAA configuration
The table shows what your BAA covers in an organization that has enabled HIPAA but hasn't applied the HIPAA configuration. Members can still use Claude Code and Cowork in that organization where an Owner has them turned on.
Product | Coverage under your BAA |
Claude Code in the terminal and in the Code tab of Claude Desktop, with ZDR for Claude Code | ✅ Covered through ZDR. ZDR is available for qualified accounts only |
Claude Code, without ZDR for Claude Code | ⚠️ Not covered |
Cowork | ⚠️ Not covered |
API features (on a HIPAA ready API org)
API Feature (on a HIPAA Ready API Org) | Availability |
Messages API | See table below |
Token Counting API | ✅ Covered as Eligible Services under Anthropic BAA* |
Models API | ✅ Covered as Eligible Services under Anthropic BAA* |
Org Management API | ✅ Covered as Eligible Services under Anthropic BAA* |
Compliance API | ✅ Covered as Eligible Services under Anthropic BAA* |
Computer Use | ✅ Covered as Eligible Services under Anthropic BAA* |
Batch API | ❌ Not covered under Anthropic BAA and not accessible for HIPAA-Ready API users |
Files API [beta] | ❌ Not covered under Anthropic BAA and not accessible for HIPAA-Ready API users |
Skills API [beta] | ❌ Not covered under Anthropic BAA and not accessible for HIPAA-Ready API users |
Code Execution | ❌ Not covered under Anthropic BAA and not accessible for HIPAA-Ready API users |
Web Fetch | ❌ Not covered under Anthropic BAA and not accessible for HIPAA-Ready API users |
External MCP | ⚠️ Available to use but sending data to 3rd parties via this feature isn’t covered under Anthropic’s BAA. Administrators who enable these features are responsible for ensuring their workforce uses them in compliance with applicable legal obligations. |
Data retention periods within a HIPAA-Enabled API Organization are described in Anthropic’s public documentation.
Messages API features
The Messages API is covered as an Eligible Service under your BAA. The following Messages API features are covered under your BAA. Messages API features not listed below are not covered under your BAA.
Messages API Feature | Availability |
Prompt Caching | ✅ Covered as Eligible Services under Anthropic BAA* |
Structured Outputs | ✅ Covered as Eligible Services under Anthropic BAA* |
Memory | ✅ Covered as Eligible Services under Anthropic BAA* |
Web Search | ✅ Covered as Eligible Services under Anthropic BAA* |
Bash tool | ✅ Covered as Eligible Services under Anthropic BAA* |
Text Editor tool | ✅ Covered as Eligible Services under Anthropic BAA* |
*Covered under versions of the BAA accepted after 4/1/26
Product BAA coverage by surface
In this table, "the HIPAA configuration" is the configuration that the Primary Owner applies to Claude Code (local mode) and Cowork (local mode). Applying it is a separate step from enabling HIPAA. See Unified Claude Coverage for HIPAA customers.
CLAUDE ENTERPRISE(limited to features listed below) |
|
Core chat features | BAA coverage status |
Chat | ✅ Eligible under BAA |
Projects (in chat) | ✅ Eligible under BAA ⚠️ Applies to projects in chat only. Does not include projects in other products, which are not covered, even if accessible in your organization. |
Artifacts (in chat) | ✅ Eligible under BAA ⚠️ Applies to artifacts in chat only. Does not include published artifact pages or artifacts in Cowork (local mode) or Code (local mode), which are not covered, even if accessible in your organization. |
File creation & code execution | ✅ Eligible (excl. network / ext. sites) |
Voice | ✅ Eligible under BAA |
Web search | ✅ Eligible under BAA |
Research | ✅ Eligible under BAA |
Integrations (3rd-party data flows) | BAA coverage status |
MCPs / Connectors | ⚠️ 3P data flows not covered by Anthropic BAA |
Enterprise Search ("Ask Your Org") | ⚠️ 3P data flows not covered by Anthropic BAA |
Claude in Chrome | ⚠️ 3P data flows not covered by Anthropic BAA |
Skills | ⚠️ Available but not covered under BAA |
Claude Code | BAA coverage status |
Claude Code with a Claude Console API key | ✅ Eligible only with ZDR enabled |
Claude Code in the terminal (via Claude Enterprise sign-in) | ✅ Eligible with the HIPAA configuration applied
✅ Eligible with ZDR enabled (for qualified accounts) |
Claude Code in the Code tab of Claude Desktop | ✅ Eligible with the HIPAA configuration applied
✅ Eligible with ZDR enabled (for qualified accounts) |
Claude Code cloud sessions, whether started from Claude Code on the web, Claude Desktop, or | ❌ Not covered under BAA |
Claude Code Review (beta) | ❌ Not covered under BAA |
Claude Code Security (beta) | ❌ Not covered under BAA |
Claude Code Computer Use (beta) | ❌ Not covered under BAA |
Claude Code Remote Control (beta) | ❌ Not covered under BAA |
Claude Code in the Claude mobile app | ❌ Not covered under BAA |
Claude Code extensions for VS Code and JetBrains | ⚠️ Available but not covered under BAA |
Claude Code through an LLM gateway or a custom base URL | ⚠️ Available but not covered under BAA |
Claude Code through Amazon Bedrock, Google Cloud's Agent Platform, or Microsoft Foundry | ⚠️ Available but not covered under BAA |
Cowork | BAA coverage status |
Cowork in Claude Desktop | ✅ Eligible with the HIPAA configuration applied |
Cowork in the cloud | ❌ Not covered under BAA |
Other beta features | BAA coverage status |
Claude Design (beta) | ❌ Not covered under BAA |
Claude Slides (beta) | ❌ Not covered under BAA |
Claude Docs (beta) | ❌ Not covered under BAA |
CLAUDE PLATFORM (1P API) |
|
Native 1P API features | BAA coverage status |
Messages API (prompt caching, structured outputs, memory, web search, bash tool, text editor tool) | ✅ Eligible under BAA |
Token Counting, Models, Org Management, Compliance APIs | ✅ Eligible under BAA |
Computer Use | ✅ Eligible under BAA |
Batch API, Files API, Skills API, Code Execution, Web Fetch | ❌ Not covered under BAA |
External MCP | ⚠️ 3P data flows not covered by Anthropic BAA |
ZDR-Eligible (covered under BAA with ZDR) | BAA coverage status |
Claude Code with a Claude Console API key | ✅ Eligible only with ZDR enabled (for qualified accounts) |
CLAUDE IN MICROSOFT FOUNDRY |
|
API features (with the HIPAA configuration enabled) | BAA coverage status |
Claude API through Microsoft Foundry (Anthropic-hosted or Microsoft-hosted) | ✅ Eligible under BAA. Some features, such as the Compliance API, are not available in Foundry. For a list of unavailable features, see Claude in Microsoft Foundry. |
Please see our Trust Portal for more information about our compliance commitments.
