Skip to main content

Does Anthropic crawl data from the web, and how can site owners block the crawler?

Updated over a week ago

As per industry standard, Anthropic uses a variety of robots to gather data from the public web for model development, to search the web, and to retrieve web content at users’ direction. Anthropic uses different robots to enable website owner transparency and choice. Below is information on the three robots that Anthropic uses and how to set your site preferences to enable those you want to access your content and limit those you don’t.

Bot

Use

What happens when you disable it

ClaudeBot

ClaudeBot helps enhance the utility and safety of our generative AI models by collecting web content that could potentially contribute to their training.

When a site restricts ClaudeBot access, it signals that the site's future materials should be excluded from our AI model training datasets.

Claude-User

Claude-User supports Claude AI users. When individuals ask questions to Claude, it may access websites using a Claude-User agent.

Claude-User allows site owners to control which sites can be accessed through these user-initiated requests. Disabling Claude-User on your site prevents our system from retrieving your content in response to a user query, which may reduce your site's visibility for user-directed web search.

Claude-SearchBot

Claude-SearchBot navigates the web to improve search result quality for users. It analyzes online content specifically to enhance the relevance and accuracy of search responses.

Disabling Claude-SearchBot on your site prevents our system from indexing your content for search optimization, which may reduce your site's visibility and accuracy in user search results.

As part of our mission to build safe and reliable frontier systems and advance the field of responsible AI development, we’re sharing the principles by which we collect data as well as instructions on how to opt out of our crawling going forward:

  • Our collection of data should be transparent. Anthropic uses the Bots described above to access web content.

  • Our crawling should not be intrusive or disruptive. We aim for minimal disruption by being thoughtful about how quickly we crawl the same domains and respecting Crawl-delay where appropriate.

  • Anthropic’s Bots respect “do not crawl” signals by honoring industry standard directives in robots.txt.

  • Anthropic’s Bots respect anti-circumvention technologies (e.g., we will not attempt to bypass CAPTCHAs for the sites we crawl.)

To limit crawling activity, we support the non-standard Crawl-delay extension to robots.txt. An example of this might be:

User-agent: ClaudeBot

Crawl-delay: 1

To block a Bot from your entire website, add this to the robots.txt file in your top-level directory. Please do this for every subdomain that you wish to opt out from. An example of this is:

User-agent: ClaudeBot

Disallow: /

Opting out of being crawled by Anthropic Bots requires modifying the robots.txt file in the manner above. Alternate methods like blocking IP address(es) from which Anthropic Bots operates may not work correctly or persistently guarantee an opt-out, as doing so impedes our ability to read your robots.txt file. If a crawler has a source IP address on this list, it indicates that the crawler is coming from Anthropic.

You can learn more about our data handling practices and commitments at our Help Center. If you have further questions, or believe that our Bots may be malfunctioning, please reach out to [email protected]. Please reach out from an email that includes the domain you are contacting us about, as it is otherwise difficult to verify reports.

You can be notified of substantial changes to this article by clicking here and completing the form:

Did this answer your question?