Skip to main content

I have a zero data retention agreement with Anthropic. What products does it apply to?

This article is about certain commercial products, including the Anthropic Messages API and Claude Code on Enterprise plans. For our consumer products such as Claude Free, Pro, Max and when accounts from those plans use Claude Code, see here.

Some Claude Platform (Claude API) and Claude Code for Enterprise customers, subject to Anthropic’s approval, may have arrangements under which Anthropic does not store their inputs or outputs except where needed to comply with law or combat misuse or harm. Under these arrangements, Anthropic still retains User Safety classifier results in order to enforce our Usage Policy. These arrangements are distinct from Anthropic’s default approach to data retention.

Under these agreements, the only products to which zero data retention applies are eligible Anthropic APIs, Anthropic products that use your Commercial organization API key (including Claude Code accessed via the API), and Claude Code for Enterprise plans. To learn more about eligible Anthropic APIs, see our Developer Docs. To learn more about Claude Code on Enterprise plans, see our Claude Code Docs.

Additionally, for Covered Models, we require limited data retention and review as a part of our safety work. To learn more about Covered Models and these requirements, see here.

If you’re a current or prospective Claude Platform or Claude Code on Enterprise plan customer with questions about zero data retention, please reach out to our Sales Team. Note that zero data retention requests are reviewed and applied on a per-organization basis, so if you have multiple organizations, please ensure this is conveyed to our Sales Team. Claude Platform users can confirm that ZDR is applied to their account under Settings > Privacy Controls > Data retention period on their account.

If you have questions about Anthropic's Business Associate Agreement (BAA), which is only available to customers who use our HIPAA-eligible services, including those that qualify for zero data retention, please also read this article. As part of the BAA, customers of Anthropic’s HIPAA-eligible services are subject to certain configuration requirements and limitations on what features/integrations are available (e.g., the BAA would not apply to use of the web search functionality).

Did this answer your question?