Skip to main content

How to get support

This guide explains how to get support for your Claude or Console account. Different support options are available depending on your plan. Support is provided in writing through the support messenger and email. We don't offer phone support.

Pro and Max plans, Team and Enterprise plan owners, and Console Admins

You have full access to:

  • All help documentation

  • Fin, our AI support bot

  • Further assistance from our Product Support team

While we don't offer phone or live chat support, our Product Support team will gladly assist you through our support messenger.

Note for Enterprise admins: Primary Owners and Owners can configure which members of their organization reach human support by designating support contacts. By default, Admins and Owners keep human support access. For configuration details, see Designate support contacts for human support.

Seeking support for Claude

  1. Log in to your Claude account.

  2. Click your initials or name in the lower left corner and select “Get help” from the menu.

  3. In the support messenger:

    • Search help resources

    • Chat with Fin, our AI support bot

  4. Click “Send us a message” to start chatting with Fin.

  5. Click "Accept," then select your issue from the available options.

  6. Depending on the selected issue, provide additional details when prompted.

  7. If your issue requires additional investigation or input from our Product Support team, Fin will pass your inquiry along. The team's reply appears in this same conversation. You'll see it in the messenger and receive a copy by email at the address on your Claude account, so you don't need to keep this window open.

Seeking support for the Claude API or Console

  1. Log in to your Console account.

  2. Click your initials or name in the lower left corner of the Console and select “Get help” from the menu.

  3. This will open a support messenger in the lower right corner of the Console.

  4. In the support messenger:

    • Search help resources

    • Chat with Fin, our AI support bot

  5. Click “Send us a message” to start chatting with Fin.

  6. Click "Accept," then select your issue from the available options.

  7. Depending on the selected issue, provide additional details when prompted.

  8. If your issue requires additional investigation or input from our Product Support team, Fin will pass your inquiry along. The team's reply appears in this same conversation. You'll see it in the messenger and receive a copy by email at the address on your Claude account, so you don't need to keep this window open.

Seeking support for any account type from the Help Center

Users who are logged in to their Claude or Console accounts will be able to click the icon in the lower right corner of any Help Center page to open the support messenger and start chatting with Fin.

What happens after you message us

Support is asynchronous. After your request reaches our team, a specialist investigates and replies in the same conversation. Response times vary by plan and by the severity of the issue.

Chat and email are the same conversation

  • Every reply we send appears in the support messenger and is emailed to the address on your Claude account (the account you were signed in with when you started the conversation).

  • Replying to that email continues the same conversation. You don't need to return to the chat, and you can close the chat window at any time without missing our reply.

  • Keep one conversation per issue. Opening a second request for the same problem creates a duplicate that has to be re-triaged, which usually slows the answer down. If you haven't heard back, reply in your existing conversation instead.

Keep colleagues in the loop

  • A conversation started in the messenger includes only you. To bring in a colleague, such as the affected user or your IT admin, reply to the conversation from the email thread and cc them. Their replies join the same conversation.

  • If you're reporting an issue on behalf of someone else, include their work email address, any error messages or screenshots, and when the issue started in your first message. This avoids an extra round of questions.

  • Enterprise organizations can also designate support contacts.

Team and Enterprise plan non-owners, and Console non-Admins

You’ll chat with Fin, an AI support agent, to help answer your questions.

Team plans and Console organizations

Human specialist support is not directly available for your account seat type. If Fin can't find a resolution and you need to escalate to our human team of specialists, your account's Primary Owner, Owner, or Console Admin can reach out on your behalf.

Enterprise plans

Primary Owners and Owners can designate support contacts: members who can reach human support without holding an Owner role. If you're a designated support contact, you'll have the option to wait for a human when chatting with Fin. Otherwise, Fin will handle your conversation, and if escalation is needed, your account's Primary Owner, Owner, or a designated support contact can reach out on your behalf.

For configuration details, see Designate support contacts for human support.

Free Claude users

Free Claude users have access to:

  • All help documentation

  • Fin, our AI support bot

  • Account deletion support in cases where self-serve is unavailable

To get support:

  1. Log in to your Claude.ai account.

  2. Click your initials or name in the lower left corner.

  3. Select "Get help."

  4. Use the support messenger to:

    • Search help resources.

    • Chat with Fin, our AI support bot.

Unable to log in?

If you can't access your account, we can still help with:

  1. Account deletion

  2. Data exports

  3. Subscription support

To request assistance:

  1. Click the message icon in the lower right corner of the Help Center.

  2. Start a conversation.

  3. Select "I can't login."

About subscription support

If you're a paid subscriber having trouble accessing your account, our team can:

  • Help locate login information

  • Process subscription cancellations

  • Check refund eligibility

Note: In order to assist with these tasks, we will need to validate details about your account and the payment method used.

Designated point of contact for users in the EU

Users in the EU can find instructions on how to find the single point of contact for users in the EU under the DSA here: Designated point of contact for users in the EU.

Report compliance concerns - UK and Australian users

  • Users in the UK can find instructions to report non-compliance with UK OSA duties here: Report a concern. This includes reporting related to illegal content safety duties, content reporting obligations, freedom of expression and privacy, or the use of proactive technology by Anthropic in breach of Anthropic’s Terms of Service.

  • Users in Australia can find instructions to report non-compliance with the DIS Standard and information about the role and functions of the eSafety Commissioner here: Report a Concern: Australian DIS Standard compliance.


Frequently asked questions

Do you offer phone or video support?

No. Support is provided in writing through the messenger and email. Enterprise customers who need a live working session can arrange one through their Anthropic account team.


Can I close the chat window while I wait?

Yes. Replies are delivered to the messenger and to your account email, so you won't miss one.

Which email address will you use to reply?

The email address on the Claude account you were signed in with when you started the conversation.
​

I haven't heard back. Should I open another request?

No. Reply in your existing conversation, in the messenger or by email, and it moves back into the queue with its history intact.
​

I have a business-critical outage. Is there a faster path?

Organization owners and admins on qualifying Enterprise plans have prioritized options in the messenger. Platform status is always available on our status page.

Does chatting with Fin impact Claude usage or spend limits?

No. Chatting with Fin will not impact Claude usage or spend limits.

Did this answer your question?