Skip to main content

What Cookies Does Anthropic Use?

The following tables provide brief descriptions of the cookies used on Anthropic websites.

These tables may be updated from time to time. Please take a look at our Cookie Policy if you'd like more information on how and why we use cookies.

Necessary Cookies

Necessary cookies are used to provide basic functionality of our Services and cannot be refused - for example: authentication, site preferences (including cookie opt-out preference), or security.

Cookie Name

Purpose

Domain

First or Third Party

Lifespan

sessionKey

Authentication

.anthropic.com, .claude.ai, console.anthropic.com

First

1 month

sessionKeyV2

Authentication

.anthropic.com, .claude.ai, console.anthropic.com

First

1 hour

activitySessionId

Authentication

.anthropic.com, claude.ai, .console.anthropic.com

First

12 hours

CH-prefers-color-scheme

Preferences

.anthropic.com, claude.ai, .console.anthropic.com

First

1 year

lastActiveOrg

Preferences

.anthropic.com, claude.ai,

First

1 year

__ssid

Security

.anthropic.com, .claude.ai

First

13 months

anthropic-device-id

Security

claude.ai,

.console.anthropic.com

First

10 months

anthropic-consent-preferences

Security

.anthropic.com, .claude.ai

First

1 year

console-sidebar-expanded

Preferences

.anthropic.com, .claude.ai

First

1 year

user-sidebar-visible-on-load

Preferences

.claude.ai

First

1 year

cai_touch

Security

.claude.ai

First

1 year

__stripe_mid

Security

.anthropic.com, .claude.ai

Stripe

1 year

__cf_bm

Security

.anthropic.com, claude.ai, .console.anthropic.com

Cloudflare

30 minutes

cf_clearance

Security

.anthropic.com, claude.ai, .console.anthropic.com

Cloudflare

1 year

Google security cookies (various)

Functionality and Security

.google.com

Google

various

intercom-device-id-#######

Functionality and Security

.anthropic.com, .claude.ai

Intercom

9 months

intercom-id-#######

Support Preferences

.anthropic.com, .claude.ai

Intercom

1 week

intercom-session-#######

Support Preferences

.anthropic.com, .claude.ai

Intercom

1 week

__Secure-ROLLOUT_TOKEN

Functionality

.anthropic.com, .claude.com

YouTube

6 months

__Secure-YEC

Security

.anthropic.com, .claude.com

YouTube

13 months

__Secure-YENID

Security

.anthropic.com, .claude.com

YouTube

13 months

__Secure-YNID

Support Preferences

.anthropic.com, .claude.com

YouTube

6 months

VISITOR_INFO1_LIVE

Security Advertising

.anthropic.com, .claude.com

YouTube

6 months

VISITOR_PRIVACY_METADATA

Functionality

.anthropic.com, .claude.com

YouTube

6 months

YSC

Security

.anthropic.com, .claude.com

YouTube

Session

Analytics Cookies

Analytics cookies are not necessary to deliver our Services, but they do enhance performance of our Services - for example: analyzing website traffic or performance, or understanding how you interact with our website or Services. You can control how and when your personal data is shared or used by clicking here or enabling global privacy controls.

Cookie Name

Purpose

Domain

First or Third Party

Lifespan

ajs_anonymous_id, ajs_user_id

Performance and Analytics

.anthropic.com, claude.ai

First

1 year

Google Analytics cookies (various)

Performance and Analytics

various (more info)

Google

various

li_giant

Conversion tracking analytics

.anthropic.com, claude.ai

LinkedIn

7 days

oribi_cookie_test

Conversion tracking analytics

.anthropic.com, claude.ai

LinkedIn

Session

oribili_user_guid

Analytics

.anthropic.com, claude.ai

LinkedIn

1 year

ln_or

Analytics

.anthropic.com, claude.ai

LinkedIn

1 day

Marketing Cookies

Marketing cookies are not necessary to deliver our Services, but they do help us market our Services more effectively to users that we, our service providers, and our business partners believe may be interested in using our Services. They also help provide us with aggregated reporting and help us know when marketing content has been shown to you. You can control how and when your personal data is shared or used by clicking here or enabling global privacy controls.

Cookie Name

Purpose

Domain

First or Third Party

Lifespan

Google Advertising cookies (various)

Targeted Marketing

various

Google

various

_fbc

Targeted Marketing

.anthropic.com, claude.ai

Facebook

2 years

_fbp

Targeted Marketing

.anthropic.com, claude.ai

Facebook

90 days

_rdt_uuid

Targeted Marketing

.anthropic.com, claude.ai

Reddit

1 year

_rdt_cid

Targeted Marketing

.anthropic.com, claude.ai

Reddit

1 year

_ttclid

Targeted Marketing

.anthropic.com, claude.ai

TikTok

90 days

guest_id

Targeted Marketing

.twitter.com

Twitter

348 days

guest_id_ads

Targeted Marketing

.twitter.com

Twitter

348 days

guest_id_marketing

Targeted Marketing

.twitter.com

Twitter

348 days

personalization_id

Targeted Marketing

.twitter.com

Twitter

348 days

muc

Targeted Marketing

.t.co

Twitter

400 days

muc_ads

Targeted Marketing

.t.co

Twitter

400 days

_uetsid

Targeted Marketing

claude.ai, claude.com

Microsoft

1 day

_uetvid

Targeted Marketing

claude.ai, claude.com

Microsoft

390 days

_uetmsclkid

Targeted Marketing

claude.ai, claude.com

Microsoft

90 days

MUID

Targeted Marketing

bing.com

Microsoft

390 days

Cookie Settings

You can control how and when your personal data is shared or used in the following ways:

  1. Clicking on "Terms and policies > Privacy choices" in the footer of our main website (anthropic.com)

  2. Clicking on "Settings > Help > Your privacy choices" in the overflow menu of claude.ai:

  3. Enabling global privacy controls in your browser

Did this answer your question?