Skip to main content

Terms of Service Updates

Updated yesterday

At Anthropic, we review our policies and terms to ensure we’re providing the highest level of protection and clarity for our users. This support article covers the changes to our Consumer Terms of Service that take effect April 15, 2024.

We encourage you to read our updated Terms of Service in full, but here is a summary of key changes:

  • Enhanced clarity. With some help from Claude, we reorganized and simplified our Terms of Service to make them easier to understand.

  • “Provider” definition. We updated the definition of “Providers” to include our affiliates, licensors, distributors, and service providers. We also clarified that our Providers are intended third-party beneficiaries of specified disclaimers and limitations of liability.

  • Software updates. We clarified our terms about software updates, including that we may offer automatic updates to our software to ensure our users have access to the latest version.

  • Open Source. We have also clarified that our software may include open source software and describe how open source license terms interact with our Consumer Terms of Service.

Did this answer your question?