Skip to main content

Consumer Terms of Service Updates

Updated yesterday

This support article covers the changes to our Consumer Terms of Service that take effect May 1, 2024. At Anthropic, we review our policies and terms to ensure we’re providing the highest level of protection and clarity for our users.

We encourage you to read our updated Consumer Terms of Service in full, but at a high level, our latest updates provide clarity about how you can pay for and manage your subscription to our consumer services (like Claude Pro), if you purchased your subscription via an app.

In case you haven't heard, Claude is now available as an iOS app via the Apple App Store, putting the power of AI right in your pocket! And for businesses looking to supercharge their productivity, the new Team plan helps you collaborate with Claude like never before.

Did this answer your question?