Skip to main content

Who owns and manages the data of my team?

Updated yesterday

This article provides important information about your Claude for Work account associated with your organization's Claude for Work plan (Team or Enterprise plans). It includes details about data access and control that were shared with you when your Claude for Work plan account was set up.

This article is about our commercial products such as Claude for Work and the Anthropic API. For our consumer products such as Claude Free, Pro, Max and when accounts from those plans use Claude Code, see here.

Account Management

Your organization's designated Primary Owner manages your Work account and all associated data. This includes the ability to request access to your user data through data exports, which may contain your conversations with Claude, uploaded files, and usage patterns. Primary Owners can also remove your access to the Claude for Work plan account if necessary.

Your organization determines which Claude services and features you can access in your Claude for Work plan account and they may choose to limit certain functionality.

Governing Agreements

The use of your Claude for Work plan account is governed by the agreement between Anthropic and your organization. Please contact your Primary Owner for details of this agreement.

While Anthropic’s Privacy Policy describes how we collect, use, and share personal information when acting as a data controller in providing the Claude services to your organization, please note that the Anthropic Consumer Terms of Service and Privacy Policy do not apply to the use of the Claude for Work plan where Anthropic acts as the data processor.

Organizational Policies

Your organization may have its own internal policies regarding usage of Claude for Work plan. Please refer to your Primary Owner for guidance.

Questions about Privacy

If you have any questions about data privacy in your Claude for Work plan account, we encourage you to contact your organization's account owner(s).

Did this answer your question?