Skip to main content

Does Anthropic Act as a Data Processor or Controller?

Updated over a month ago

This article is about our commercial products such as Claude for Work and the Anthropic API. For our consumer products such as Claude Free, Pro, Max and when accounts from those plans use Claude Code, see here.

When a commercial customer creates a Claude for Work account (Team or Enterprise plan), under our Commercial Terms of Service the customer is the "Controller" of the data submitted by its Users. This means:

  • The customer has control over who can be a member of their team and provides us with instructions for how submitted data can be used.

  • The customer may access and export data (such as conversation history) submitted by its Users.

  • Anthropic acts as a "Processor" of the data on behalf of the customer. Anthropic only processes the data as instructed by the customer in order to provide the Claude service.

  • Anthropic does not use the data you share when using our commercial products to train our models, unless you choose to participate in our Development Partner Program.

In summary, for Claude for Work, the customer organization maintains control over their Users' data, and Anthropic only processes that data to provide the service on the customer's behalf, according to our agreement. You should consult with your organization's administrators regarding Claude usage policies.

Resources

For more details on our data practices, please see the:

Did this answer your question?