Please refer to our Privacy Center for more information about this.Related ArticlesWhat Certifications has Anthropic obtained?How does Anthropic protect the personal data of Claude users?Supplemental Anthropic Interviewer Privacy PolicyPrivacy rights requests relating to Anthropic’s training dataAnthropic Interviewer sessions completed after September 29, 2026