Skip to main content

Export your Claude data

Data exports are available to individual Claude users on Free, Pro, Max, and Ultra plans. Data exports include conversation data and the user data for your account, along with any voice recordings you've shared with Anthropic. They don't include the original files you uploaded. Data exports don’t yet include your saved Personal Finance dashboard. They include your saved monthly recaps, with some exceptions. For details, see Is my recap in my data export? in See your monthly recap. Exports list artifacts as links.

If you’re on a Team or Enterprise plan, you can export your own data once an organization Owner or Primary Owner turns this on. Primary Owners export the whole organization’s data instead.

Individual Claude users can export user information and chat history from Settings > Privacy on the web app or Claude Desktop. It's not possible to run an export from Claude for iOS or Android.

To export your data:

  1. Click “Export data”.

Once the export has been processed, you will receive a download link via email.

Please note:

  • There may be a small delay while the export is generated.

  • The email will be sent to the address associated with your account.

  • You must be signed in to your account to download your data using this link.

  • The download link will expire 24 hours after it's created, and it may work only once, so download the file right away.

  • If your link expires, you can request a new one by repeating the export process. If the link was emailed to you because your personal account closed, you can't repeat the export. If it has expired or won't open, contact Support soon: once the account's data is deleted, the export can't be sent again. An owner of your organization may need to reach out for you.


Export your data on a Team or Enterprise plan

If you’re on a Team or Enterprise plan, you can export your own chats by following the steps above once an owner turns on the “Allow members to export their own data” setting for your organization. If you don’t see the “Export data” button, ask an owner whether the setting is on. The export includes your own chats and links to artifacts you own. It doesn’t include the contents of files you uploaded. If you leave the organization, you may not be able to open those links.

Important: Primary Owners don’t see the “Export data” button in their personal settings. Primary Owners export the whole organization’s data from Organization settings > Data and privacy instead. Learn more about exporting your organization’s data.


Artifacts in your export

Note: We’re removing artifacts’ saved data from exports. Until this change reaches you, your export may still include it.

Your export includes a list of artifacts with a link to each one. The list can also include details such as title, description, type, dates, view counts, and how many people each artifact is shared with.

Your export also includes your Claude profile, a list of the artifacts you added or asked to add to your profile or Explore, and your hearts. Each heart shows when you gave it, plus the artifact's link if it's still public.

The export doesn’t include artifacts’ text, files, saved data, comments, or earlier versions. It also doesn’t include files uploaded to artifacts. The list doesn’t include deleted artifacts or legacy artifacts (made in a chat before September 16, 2026). The text of a legacy artifact is usually in its chat.

To open a link, sign in with an active Claude account that has access to the artifact. A link won’t open if the artifact is no longer available. To keep your own copy, open the artifact, then export or download it, if that’s available. Learn more about viewing and exporting artifacts.

A large export may split the list across several ZIP files. Unzip each file into its own folder, because the parts may overwrite each other.

Important: Save any artifacts you want to keep before you delete or close your account. You can’t open the links afterward. The export we email you when your personal account closes doesn’t include artifacts.


Can I import or migrate this data to another Claude account?

Exported data can't be imported into another personal Claude account, and we don't support migrating data between personal accounts.

If you're joining a Team or Enterprise organization, you can bring much of your work directly into the organization's workspace without an export. Not everything moves. You can do this only if you use the same email address for your personal account and your organization. For details, see Move your personal Claude account to a Team or Enterprise organization.

Did this answer your question?