Skip to main content

Export your Claude data

Data exports are available to individual Claude users on Free, Pro, Max, and Ultra plans. Data exports include conversation data and the user data for your account, along with any voice recordings you've shared with Anthropic. They don't include the original files you uploaded. Data exports don’t yet include your saved Personal Finance dashboard. On Pro, Max, and Ultra plans, they include your Claude Duet chats, working notes, and scheduled tasks, but not your files. They include your saved monthly recaps, with some exceptions. For details, see Is my recap in my data export? in See your monthly recap. Exports list artifacts as links.

If you’re on a Team or Enterprise plan, you can export your own data once an organization Owner or Primary Owner turns this on. Primary Owners export the whole organization’s data instead.

Individual Claude users can export user information and chat history from Settings > Privacy on the web app or Claude Desktop. It's not possible to run an export from Claude for iOS or Android.

To export your data:

  1. Click “Export data”.

Once the export has been processed, you will receive a download link via email.

Please note:

  • There may be a small delay while the export is generated.

  • The email will be sent to the address associated with your account.

  • You must be signed in to your account to download your data using this link.

  • The download link will expire 24 hours after it's created, and it may work only once, so download the file right away.

  • If only a small file called manifest.json downloads, open it to find the links to your data. While you're signed in to the same account, open one link at a time and let each file finish downloading.

  • Some newer chats may be in a separate ZIP file. Unzip each file into its own folder, because files with the same name may overwrite each other. In these chats, long tool results may be shortened and some details left out.

  • The export we email when a personal account closes may be missing some newer chats or their messages, so export your data before it closes.

  • If your link expires, you can request a new one by repeating the export process. If the link was emailed to you because your personal account closed, you can't repeat the export. If it has expired or won't open, contact Support soon: once the account's data is deleted, the export can't be sent again. An owner of your organization may need to reach out for you.


Export your data on a Team or Enterprise plan

If you’re on a Team or Enterprise plan, you can export your own chats by following the steps above once an owner turns on the “Allow members to export their own data” setting for your organization. If you don’t see the “Export data” button, ask an owner whether the setting is on. The export includes your own chats and links to artifacts you own. It doesn’t include the contents of files you uploaded. If you leave the organization, you may not be able to open those links. Your export doesn't have a separate Claude Meetings (beta) folder yet.

Important: Primary Owners don’t see the “Export data” button in their personal settings. Primary Owners export the whole organization’s data from Organization settings > Data and privacy instead. Learn more about exporting your organization’s data.


Artifacts in your export

Note: We’re removing artifacts’ saved data from exports. Until this change reaches you, your export may still include it.

Your export includes a list of artifacts with a link to each one. The list can also include details such as title, description, type, dates, view counts, and how many people each artifact is shared with.

Your export also includes your Claude profile, a list of the artifacts you added or asked to add to your profile or Explore, and your hearts. Each heart shows when you gave it, plus the artifact's link if it's still public.

The export doesn’t include artifacts’ text, files, saved data, comments, or earlier versions. It also doesn’t include files uploaded to artifacts. The list doesn’t include deleted artifacts or legacy artifacts (made in a chat before September 16, 2026). The text of a legacy artifact is usually in its chat.

To open a link, sign in with an active Claude account that has access to the artifact. A link won’t open if the artifact is no longer available. To keep your own copy, open the artifact, then export or download it, if that’s available. A download or export may not include the artifact’s saved data. Learn more about viewing and exporting artifacts.

A large export may split the list across several ZIP files. Unzip each file into its own folder, because the parts may overwrite each other.

Important: Save any artifacts you want to keep before you delete or close your account. You can’t open the links afterward. The export we email you when your personal account closes doesn’t include copies of your artifacts. Even if it lists them as links, don’t rely on the links to open.


Can I import or migrate this data to another Claude account?

Exported data can't be imported into another personal Claude account, and we don't support migrating data between personal accounts.

If you're joining a Team or Enterprise organization, you can bring much of your work directly into the organization's workspace without an export. Not everything moves. You can do this only if you use the same email address for your personal account and your organization. For details, see Move your personal Claude account to a Team or Enterprise organization.

Did this answer your question?