Skip to main content

Can you delete data that I sent via Team and Enterprise plans?

This article is about our commercial products such as Claude for Work and the Anthropic API. For our consumer products such as Claude Free, Pro, Max, Ultra and when accounts from those plans use Claude Code, see here.

While using Team and Enterprise plans, prompts and conversations in the product are maintained so you can see your conversation history in the product. You can delete your chats to remove them from your visible history.

We also retain data in our backend systems as described here.

Read more here about deleting data sent via API.

Enterprise plan customers can also set custom retention timelines for their organization’s data.

Did this answer your question?